# Set up browser use for Team and Enterprise plans
Source: https://claude.com/docs/cowork/browser-setup

Choose which browsers Claude can use in your organization, control cookie import, and manage which sites are allowed.

You control how Claude browses the web in your organization. You can turn on the browser built into the desktop app, the Claude in Chrome extension, or both.

## Availability

Browser controls are available on [Team and Enterprise plans](https://claude.com/pricing). The built-in browser works in [Claude Desktop](https://claude.com/download) on macOS, Windows, and Linux (beta). When the desktop app is online, it's also available on web and mobile.

If your organization has **Chat and Cowork unified** turned on, check the setup article for your plan too: [Team](https://support.claude.com/en/articles/18342806) or [Enterprise](https://support.claude.com/en/articles/17444462).

## Compare the two browsers

| | Built-in browser | Claude in Chrome |
| - | - | - |
| **Where Claude works** | The side panel of the desktop app | The page users already have open in Chrome |
| **Accounts** | Ones users sign in to there, or import | Ones users are already signed in to |
| **Setup** | Nothing to install, but the desktop app needs to be open and online | Deploy or install the extension |

The built-in browser is separate from users' own browsers. In the built-in browser, Claude doesn't see logins from users' own browsers unless they choose to import them.

With either browser, web tasks consume more usage than regular chats.

## Approvals and safety

Both browsers run the same safety layers:

* In Manual, Claude asks before acting on a site for the first time, unless the user has already allowed it
* In Auto, automated safety checks run before most actions
* Some high-risk sites are blocked

Those automated checks can see the latest screenshot, and Anthropic can keep a copy of that screenshot in its record of the check. Both are also designed to hide some sensitive information users enter, such as passwords and credit card information, but detection won't catch everything. Check [Use the built-in browser](/docs/cowork/built-in-browser) and [Use Claude in Chrome safely](https://support.claude.com/en/articles/12902428) for details.

> [!NOTE]
>
> **Legacy:** For users whose message box shows **Chat** and **Cowork**, Manual is **Manually approve** and Auto is **Automatically approve**.

To stop users from choosing **Skip all approvals** for scheduled tasks and the built-in browser, go to [**Organization settings > Capabilities**](https://claude.ai/admin-settings/capabilities) and turn off the **Allow "Skip all approvals" mode** setting.

## Turn the built-in browser on or off

First, check whether the built-in browser is already on for your plan:

* **Team plans:** On by default.
* **Enterprise plans:** On by default unless you've turned it off.
  * In organizations that have enabled HIPAA, the built-in browser stays off until an owner turns it on in [**Organization settings > Capabilities**](https://claude.ai/admin-settings/capabilities). Check [Unified Claude coverage for HIPAA customers](https://support.claude.com/en/articles/17318731) to see if your configuration includes it.

To change the setting for your organization:

1. Sign in to Claude as an Owner or Primary Owner.
2. Go to [**Organization settings > Capabilities**](https://claude.ai/admin-settings/capabilities).
3. Find **Built-in browser** and turn it on or off.

If you turn the built-in browser off, neither your users nor Claude can open it. Claude in Chrome isn't affected. On the latest desktop app, the browser in Claude Code then opens only local development servers.

> [!NOTE]
>
> On Enterprise plans, users aren't notified automatically when you turn the built-in browser on, so let them know through your internal channels.

Two Claude Code managed settings can also restrict or turn off the built-in browser. Check [how they apply to Cowork and chat](https://code.claude.com/docs/en/desktop#external-browsing-settings-also-apply-to-cowork-and-chat).

## Allow or block cookie import

Users can import cookies and site data from another browser on their computer, so sites open already signed in. Cookie import is on by default on Team and Enterprise plans. In organizations that have enabled HIPAA, it stays off until an owner turns it on.

To allow or block cookie import:

1. Go to [**Organization settings > Capabilities**](https://claude.ai/admin-settings/capabilities).
2. Under **Built-in browser**, turn **Import cookies from other browsers** on or off. This setting appears only while **Built-in browser** is on.

When it's off, users don't see any option to import cookies, and the desktop app refuses an import. They can still sign in to sites directly. Cookies and site data imported earlier stay until the user clears their browsing data or they expire. A change can take up to an hour to reach a desktop app that's already running.

If your organization has the Compliance API turned on, changes to this setting are recorded there as `built_in_browser_data_import_enabled`. They don't appear as their own event in the audit log export.

## Turn Claude in Chrome on or off

Claude in Chrome is on by default on Team plans. On Enterprise plans, it turns on by default unless you've already disabled it. In organizations that have enabled HIPAA, the Claude in Chrome extension stays off until an Owner or Primary Owner turns it on in **Organization settings**.

To change the setting for your organization:

1. Open the [Claude in Chrome settings](https://claude.ai/admin-settings/browser-extension). Depending on your layout, you'll land on **Organization settings > Claude in Chrome**, or on **Browser access** in **Organization settings > Capabilities**.
2. Turn Claude in Chrome on or off.

Your site allowlist and blocklist apply to both the extension and the built-in browser, including the browser in Claude Code. To edit them, select **Manage site permissions** under **Browser access**. If you don't see **Browser access**, the lists are in **Organization settings > Claude in Chrome**, under **Site permissions**. Check [Claude in Chrome admin controls](https://support.claude.com/en/articles/13065128) for setup, deployment, and pilot guidance.

> [!TIP]
>
> **Best practice:** For organizations handling sensitive data, we recommend a restrictive allowlist.

## Secure sign-in form

In the built-in browser and Claude in Chrome, Claude may ask users to enter their sign-in details in a secure sign-in form, including in scheduled tasks and on single sign-on pages. The form is designed to keep passwords out of the conversation with Claude, but it doesn't remove every risk. It has no setting of its own: if you turn a browser off, Claude can't request the form for that browser. For tasks started on claude.ai or in the Claude app, the form needs Claude Desktop on macOS or Windows.

The secure sign-in form and [sign-in codes](/docs/cowork/built-in-browser#sign-in-codes) aren't available in some organizations, including those that have enabled HIPAA, zero data retention, or customer-managed encryption keys.

## Allow or block finding sign-in codes

Users can have Claude find a one-time sign-in code in their connected apps, such as email, and offer it for them to approve. A code that Claude finds stays in the chat and in any compliance logs. This feature [isn't available in some organizations](#secure-sign-in-form).

* **Team plans:** On by default.
* **Enterprise plans:** Off by default. On January 19, 2027, it turns on by default where it's available, unless an owner has chosen to keep it off.

To choose whether Claude can find sign-in codes, go to [**Organization settings > Capabilities**](https://claude.ai/admin-settings/capabilities) and turn **One-time sign-in codes** on or off. The setting applies to everyone in your organization and also covers [passcodes](/docs/cowork/built-in-browser#pins-security-answers-api-keys-and-passcodes). When it's off, users can still type a sign-in code themselves, but Claude can't find a passcode for them to approve. A change can take up to an hour to reach a desktop app that's already running.

On Enterprise plans, to keep the setting off past January 19, 2027, go to [**Organization settings > Capabilities**](https://claude.ai/admin-settings/capabilities) before January 18. Under **One-time sign-in codes**, click **Keep disabled**, even though the setting already shows as off.

## Allow or block CAPTCHA attempts

The **CAPTCHAs and other human checks** setting lets users select **Let Claude try** when a site shows a CAPTCHA, for example in the built-in browser or Claude in Chrome. The setting is off by default on Team and Enterprise plans, and isn't available to organizations that have enabled HIPAA. While it's off, users can still complete a check themselves.

To turn it on, sign in as an Owner or Primary Owner, go to [**Organization settings > Capabilities**](https://claude.ai/admin-settings/capabilities), and turn on the **CAPTCHAs and other human checks** setting. On Enterprise plans, users with custom roles also need the capability of the same name. If a list of roles opens, review the selected ones, then click **Turn on**.

## Help users choose a browser

If you turn on both browsers, each user can choose which one Claude opens first. Users who already use Claude in Chrome keep it as their default, and everyone else starts with the built-in browser. To help your users change the default, share these steps:

1. Go to **Settings > Capabilities** and find **Where Claude works**. If you don't see that section, go to **Settings > General** and find **Tasks**.
2. Under **Preferred browser**, choose **Built-in browser** or **Chrome (Claude in Chrome)**.

> [!NOTE]
>
> **Legacy:** If the message box shows **Chat** and **Cowork**, find **Preferred browser** in **Settings > Cowork**.

If a user's preferred browser isn't available, Claude continues with the other one. If they asked for a browser by name, Claude asks before switching.

Users can also start browser tasks from the web or their phone. Check [Use the built-in browser](/docs/cowork/built-in-browser) for what needs to be open on their computer.