# Use the built-in browser
Source: https://claude.com/docs/cowork/built-in-browser

Hand off web work to Claude in a browser beside your conversation, choose between it and Chrome, and control which sites stay signed in.

The built-in browser lets you hand off the web part of a task without giving up your own tabs. It opens beside your conversation, where you can watch Claude visit pages, click, and fill in forms. Any account you sign in to there stays available for future tasks, so choose with care.

The built-in browser comes with [Claude Desktop](https://claude.com/download) for macOS, Windows, and Linux (beta). It's available on [Pro, Max, Ultra, Team, and Enterprise plans](https://claude.com/pricing), unless your organization's owner has turned it off. Keep the desktop app open and online while Claude browses, even if your task runs in the cloud.

## Hand off web work

In Claude Desktop, describe what you want from the web, and the browser opens for you. For example:

> *Compare delivery times on these three suppliers' sites and put them in a table.*

The finished table appears in your conversation.

While Claude works, you can follow along in the side panel or move on to something else. Links you select in the conversation open there too. You can also keep steering the task from the web or your phone.

## Choose where Claude browses

You can also have Claude work in your own Chrome browser, through an extension. Each option suits a different kind of work:

| | Built-in browser | Claude in Chrome |
| - | - | - |
| **Best for** | Work you want to hand off | A page you already have open |
| **Accounts** | Ones you sign in to there, or import | Ones you're already signed in to |
| **Setup** | None | [Install the extension](https://support.claude.com/en/articles/12012173) |

If you already use Claude in Chrome, it stays your default. Otherwise, the built-in browser is the default. To change the default at any time:

1. Go to **Settings > Capabilities** and find **Where Claude works**. If you don't see that section, go to **Settings > General** and find **Tasks**.
2. Under **Preferred browser**, choose **Built-in browser** or **Chrome (Claude in Chrome)**.

> [!NOTE]
>
> **Legacy:** If your message box shows **Chat** and **Cowork**, find **Preferred browser** in **Settings > Cowork**.

To use the other browser for a single task, ask for it by name. For example:

> *Use Claude in Chrome to summarize the report I have open.*

If that browser isn't available, Claude tells you and asks before switching. If you didn't name one, Claude continues with whichever browser is available.

On Team and Enterprise plans, an owner controls both options. If one is missing, ask your admin to check [Set up browser use](/docs/cowork/browser-setup) for the settings.

On Pro, Max, and Ultra plans, you may also have a cloud browser (beta). Check [Use the cloud browser in Claude](https://support.claude.com/en/articles/18442783) for how it works.

## Browse from web and mobile

You can start a task away from your desk if your preferred browser is ready:

* **Built-in browser**: Claude Desktop needs to be open and online on your computer.
* **Claude in Chrome, from the web**: Chrome needs to be open with the extension signed in. You don't need a connected computer, unless your organization requires trusted devices.
* **Claude in Chrome, from your phone**: your conversation needs a connected computer, but the desktop app doesn't have to be open.

> [!NOTE]
>
> **Legacy:** If your message box shows **Chat** and **Cowork**, using Claude in Chrome from the web also needs a connected computer.

## Sign in to sites

> [!NOTE]
>
> Anything you sign in to inside the built-in browser is available to Claude in future Cowork sessions on that computer. Be deliberate about which sites you sign in to, especially sites that handle money or personal information.
>
> To see how long Anthropic keeps your conversations, check the Privacy Center for [individual](https://privacy.claude.com/en/articles/10023548-how-long-do-you-store-my-data) or [Team and Enterprise](https://privacy.claude.com/en/articles/7996866-how-long-do-you-store-my-organization-s-data) plans.

You can sign in to each site as you go, and your logins stay saved across sessions until you clear your browsing data or they expire. To start with sites you already use, import cookies from one of these browsers:

* **macOS and Linux (beta)**: Chrome, Edge, Brave, Chromium, or Firefox
* **Windows**: Firefox

Import isn't available from Safari. To bring your sites over:

1. The first time the built-in browser opens, find **Stay signed in to your sites** and select **Import cookies**. If you skip this prompt, open the browser panel's **⋮** menu and select **Import cookies**.
2. Choose a browser to import from.
3. Clear any site you don't want, then confirm. Every site starts selected, with banking, email, and sign-in providers labeled and listed first.

To sign out of your sites, open the same **⋮** menu and select **Clear browsing data**. You'll need to sign in to your sites again. The browser in Claude Code may be signed out too.

On Team and Enterprise plans, an owner can turn off cookie import. You won't see the option then, but you can still sign in to sites directly.

### Secure sign-in form

When a site asks you to sign in, Claude may show you a secure sign-in form. Check the site's address on the form, then enter your details or decline. The browser fills them in on the site, and the form is designed to keep your password out of your conversation with Claude. It doesn't remove every risk. For example, if a site shows what you entered, Claude may be able to read it.

Once you're signed in, Claude can act as you on that site. The form needs Claude Desktop on macOS or Windows, and isn't available on every site or in every organization. If it doesn't appear, sign in on the site yourself, and don't type your password into the chat.

## Sign-in codes

When a site asks for a one-time sign-in code, Claude can show you a secure sign-in form to type it into. The form is designed to keep a code you type out of your chat.

Claude can also find the code in your connected apps, such as email, and offer it for you to approve. Select **Fill in** to use it, or **Type it instead**. Claude sees a code that it finds, and that code stays in the chat. On some sites, you'll need to type the code yourself. Check the site named on the form, and only enter or approve a code you asked for.

Sign-in codes [aren't available in some organizations](/docs/cowork/browser-setup#secure-sign-in-form). On Team and Enterprise plans, an owner [controls whether Claude can find codes](/docs/cowork/browser-setup#allow-or-block-finding-sign-in-codes).

### PINs, security answers, API keys, and passcodes

Claude can also ask for a PIN, a security answer, or an API key in a secure form, which is designed to keep what you type out of your chat. If the site shows or keeps it on the page, Claude may be able to read it. The form isn't available on every site.

If a page asks for a shared passcode, such as one for an event, Claude can ask you for it or offer one it found. A passcode that Claude finds stays in the chat. Passcodes aren't available in every organization.

PINs, security answers, API keys, and passcodes need the latest version of Claude Desktop. On Team and Enterprise plans, the **One-time sign-in codes** setting must be on for Claude to offer a passcode it found.

## CAPTCHAs and other human checks

Claude is designed to ask you before it tries a CAPTCHA or other human check. In Claude Desktop, select **Let Claude try** to give permission, **Go to the page** to complete the check yourself, or **Dismiss** to have Claude leave it alone. Your permission covers one check on one site, for up to three minutes. **Let Claude try** isn't available on every site or in every task.

On Team and Enterprise plans, an owner has to allow **Let Claude try** first. If you complete a check yourself, tell Claude when you're done. You're responsible for following each site's terms, including any limits on automated access.

## What Claude can see

The built-in browser is separate from your own browser. In the built-in browser, Claude doesn't see logins from your own browser unless you choose to import them.

When you type into a page in the built-in browser, Claude is designed not to see:

* Passwords in password fields
* Credit card information
* One-time codes
* Other information we detect as sensitive, such as Social Security numbers

Detection won't catch everything. Other sensitive information you enter might enter Claude's context. Claude does see a [sign-in code that it finds](#sign-in-codes) in your connected apps.

> [!WARNING]
>
> Don't enter information in the browser that you don't want Claude to see.
>
> To help protect sensitive information:
>
> * Import cookies only for sites your tasks need
> * Handle payments, banking, and medical accounts yourself, in your own browser
> * Clear your browsing data after signing in to a site you don't want Claude to use again

## Approvals and safety

The permission setting in the message box switches between Auto and Manual. The built-in browser runs the same safeguards as Claude in Chrome:

* In Manual, Claude asks before acting on a site for the first time, unless you've already allowed it
* In Auto, automated safety checks run before most actions
* Some high-risk sites are blocked

To review the sites you've allowed, open the browser panel's **⋮** menu and select **Manage allowed sites**.

> [!NOTE]
>
> **Legacy:** If your message box shows **Chat** and **Cowork**, Manual is **Manually approve** and Auto is **Automatically approve**.

Any AI agent that acts in a browser can be targeted by prompt injection, where instructions hidden in a webpage try to redirect Claude. These safeguards reduce that risk but can't remove it. Start with sites you trust, stay close to tasks with real consequences, and stop the task if something looks off.

> [!WARNING]
>
> We strongly advise against using the built-in browser or Claude in Chrome to manage or take actions involving sensitive information, such as financial accounts, medical information, or other people's personal data.

## Next steps

* Check [Use Cowork safely](/docs/cowork/safety) to limit what Claude can reach
* Check [Use Claude in Chrome safely](https://support.claude.com/en/articles/12902428) before you hand off work in your own browser