# Changelog
Source: https://claude.com/docs/cowork/changelog

Release notes for Claude Desktop

**v20.24353.0**

2027-01-05

Bundled Claude Code version: 2.1.359.

For administrators of SSH hosts: SSH helper version b1ed95ffed62b0c8bc4407649cafdd5df48a5df8. SSH host launcher contracts: 1 (sessions), 2 (plugin commands).

**General**

* Changed the built-in Microsoft 365 connector where your `egressProxyPacUrl` script sends Microsoft Graph direct: it now follows the script for its other hosts too. If your proxy can't carry Microsoft sign-in, SharePoint, or `*.svc.ms`, return `DIRECT` for those hosts.
* Changed the app's own Git traffic over HTTPS to use the proxy that `egressProxyUrl` or `egressProxyPacUrl` names. Sessions now use it also when the script answers slowly. List hosts that the proxy can't carry in `NO_PROXY` in Claude Code's managed settings. If it's your first managed setting, follow "Add a key to Claude Code managed settings" in the docs, because it can turn off other policies.
* Changed the question about folder access that appears when you send a message with a folder: on Windows and macOS, pressing Enter now allows the folder. On Windows, Enter used to cancel, and the message wasn't sent.
* Changed Claude Desktop on most Windows PCs to turn hardware acceleration off after three graphics crashes in quick succession. To turn it back on, uncheck Help > Troubleshooting > Disable Hardware Acceleration.
* Changed Claude Setup on Windows with `--exe`: as administrator, it no longer installs in a scheduled task without a desktop, on another account's desktop, or as SYSTEM. Run it as SYSTEM without `--exe`: that installs the package for everyone.
* Fixed more pastes from Word and Excel changing a unit, such as 5 μg into 5 mg: just as the app opens, while you edit a sent message, and from Excel in the Code tab. Some pastes can still change units, so check doses.
* Fixed Claude Desktop getting no more updates, and the Code sandbox turning off, after an upgrade to a newer Ubuntu release. If you have already upgraded Ubuntu, download and install Claude again.
* Fixed Claude no longer opening after an update on some Windows PCs where the user folder and new apps are on a second drive. If yours shows "Claude could not start", install this version over the old one, without uninstalling it first.
* Fixed Claude Setup on Windows removing Claude for everyone on the computer when Windows refused to install a new version.
* Fixed short freezes on Windows that could come once a minute.
* Fixed Claude Desktop quitting, or GNOME logging you out, on Linux when a command that Claude runs uses up the computer's memory.

**Code**

* Changed the Claude Code version that SSH hosts need to 2.1.359. If you install Claude Code on your SSH hosts yourself, add 2.1.359 before computers update. Until you do, sessions on those hosts might not start.
* Changed hooks on Windows: a hook that is a `.sh` file now needs Git Bash. Without it, the hook doesn't run, and a `PreToolUse` hook blocks its tool call. Before you install Git Bash, set `shell` to `powershell` on hooks written for PowerShell, or they can stop blocking.
* Changed Code sessions to not start when a settings file that turns the sandbox on has a mistake that could hide its limits, such as a missing comma. Correct the file that the notice names.
* Changed Code sessions in WSL to use the proxy that `egressProxyUrl` or `egressProxyPacUrl` names. If your proxy inspects TLS, install its certificate in the WSL distribution before you update.
* Changed Continue in cloud for public repositories: Claude starts there from what is on GitHub, without your uncommitted changes and unpushed commits. Push what it needs first.
* Removed `diffie-hellman-*` key exchanges and DSA keys from the built-in SSH client, and, on third-party deployments without the Enterprise Admin Console, those exchanges from OpenSSH. Replace DSA keys, and update old servers or add `ecdh-sha2-nistp521` to `KexAlgorithms` in `sshd_config`.

**3P**

* Added `inferenceTokenWindowPeriod`: `monthly` restarts every user's token count on the first of each calendar month, UTC. It needs `inferenceMaxTokensPerWindow` and `inferenceTokenWindowHours` too. Set the hours to 720 for older versions. Update Linux devices before deploying any new setting, and don't add this one to a Claude apps gateway's configuration yet, because the gateway then doesn't start.
* Added `defaultModel`: the model that new chats, tasks, and Code sessions start on if you don't set `inferenceModels`. It can replace users' own picks once. Update all devices before you put it in a device profile.
* Added `usageLimitRequestUrl`, a link to your own page where users at a limit can ask for more, and, without the Enterprise Admin Console, `organizationHelpContact`, the person or team that users can ask for help. Update all devices before you put either in a device profile.
* Added rates for 1-hour cache writes and long prompts to `inferenceModelPricing`. `inferenceModelPricingMultiplier` can now be up to 10, and `usageTags` (beta) up to 64 tags. Update all devices before you set a multiplier above 1 or more than 16 tags: older versions can then block WSL sessions.
* Added `allowManagedHooksOnly` to Setup: `true` stops hooks from repositories, users, skills, and every plugin, including your organization's own. It also turns off `/goal`. Where a device has Claude Code managed settings, sessions follow those instead.
* Added `skillScanningAllowedFingerprints`: fingerprints of skills and plugins that the security scan blocked and that you allow. Users copy the fingerprint from the blocked item. Read the files before you add it.
* Added `projectMessagingEnabled`, off by default: with `projectCoordinatorEnabled` also on, Claude can send messages between a user's own projects after the user allows it.
* Added `displayName` to `managedMcpServers` entries. To rename a connector, change this instead of `name`, so that users keep their choices, sign-ins, and scheduled tasks.
* Added `replacesBuiltinTools.WebSearch` to `managedMcpServers` entries: web search then runs through the server's tool that you name, which must take the text as `query`. If `WebSearch` is in `disabledBuiltinTools`, remove it only for devices that have this version: older versions would search at your provider.
* Added `skillsEnabled` to remote `managedMcpServers` entries, off by default: Claude Opus 4.8 and models released after it can then use the skills that the server offers. Turn it on only for servers that you trust, because skills can run code and the server can change them at any time.
* Added Claude Desktop's skills, plugins, and, without the Enterprise Admin Console, most remote connectors to Claude Code 2.1.359 in the terminal, on the same cloud account or gateway. To opt out, set `syncClaudeAiSkills` and `syncClaudeAiPlugins` to `false` and `disableClaudeAiConnectors` to `true` in Claude Code's managed settings. If it's your first managed setting, follow "Add a key to Claude Code managed settings" in the docs, because it can turn off other policies.
* Added Research to the + menu in the Claude tab, where web search or a remote connector is available: Claude writes a report with sources. One report can take dozens of model requests, which count toward your organization's token limit.
* Added other apps' windows to the @ menu in the Claude tab on Windows: Claude gets a picture of the window that a user picks. To turn this off, set `quickEntryScreenshotsEnabled` to `false`.
* Added plan mode to chats and tasks: users can ask Claude to plan first, and it starts once they approve its plan.
* Changed Claude Desktop to show an error if your gateway redirects model requests to another host or port, or from `http` to `https`. If yours does, set your provider's base URL, such as `inferenceGatewayBaseUrl`, to the final address before you update.
* Changed devices that set both a bootstrap URL and their own inference connection: once your server has named a different one, sessions and scheduled tasks can't start after a launch until the server sends a valid connection. Keep the server reachable.
* Changed the default effort to Medium, often lower than before, for model names that the app can't match to a Claude model, such as gateway aliases. To start your default model at another level, set `defaultModelEffort`. To let users pick a level, set `behavesAs` on the `inferenceModels` entry.
* Changed new Code sessions on Claude Opus 4.6 and Sonnet 4.6 to start in Auto mode, as on newer models, unless the user or a setting has chosen another mode. To turn Auto mode off for all models, set `autoModeEnabled` to `false`.
* Changed Bypass permissions, which tasks call Skip all approvals: Claude's steps in the built-in browser and in Chrome now run without Auto mode's check and mostly without asking. Deny and ask rules still apply. To turn the mode off, set `disableBypassPermissionsMode` to `true`.
* Changed plugin marketplaces that you list in Claude Code's managed settings to update by themselves in Code sessions. To prevent this, set `"autoUpdate": false` on the entry or pin a commit.
* Changed memory in the Claude tab: after Claude has answered, it now goes over the conversation again to save what users mentioned in passing. This uses more of your organization's tokens. To turn memory off there, add `mcp__memory` to `disabledBuiltinTools`.
* Changed subagents in tasks, except scheduled ones: Claude now starts them only when users ask for them, and they work in the background, so Claude can answer messages meanwhile. There, a `PostToolUse` hook on the Agent tool now receives the subagent's start, not its report.
* Changed `PostToolUse` hooks on Bash in Code sessions: if the user writes while a command runs, the hook can run before it ends and gets no output. `CLAUDE_CODE_DISABLE_BACKGROUND_TASKS` set to `1` in Claude Code's managed settings prevents this, but keeps commands and subagents in the foreground. If it's your first managed setting, follow "Add a key to Claude Code managed settings" in the docs, because it can turn off other policies.
* Changed Code sessions to follow the variables under `env` in your Enterprise Admin Console's Claude Code settings that turn features off or set timeouts and size limits. Over SSH and in WSL, few apply. Check those already saved first: they start to apply with this update.
* Changed `isLocalDevMcpEnabled`: if it is `false`, local MCP servers of plugins that you require or install for all users now start in Code sessions. To keep them off, also set `allowedPluginMcpServers`, which limits remote servers in Code sessions too.
* Changed Claude in Chrome with the Enterprise Admin Console: it now also runs where `isLocalDevMcpEnabled` is `false`. To keep it off, turn off Claude in Chrome in the console.
* Changed plugins from your organization's Git marketplaces: files kept in Git LFS now arrive only as placeholders on every computer. If a plugin needs such a file, commit the file without Git LFS and update any pinned commit.
* Changed copies of plugins on Macs that were last used before January 15 to stay in `~/Library/Caches/claude-hostloop-plugins` until March 15. If a user misses files that they kept in a plugin's folder, look there.
* Changed entries such as `WebFetch(domain:example.com)` in `disabledBuiltinTools` to apply to web fetch in chats, tasks, and Code sessions alike.
* Fixed long replies, such as a large file that Claude writes, being cut off after 5 minutes on Amazon Bedrock. On Vertex AI, Microsoft Foundry, and gateways, this happened when Claude asked again after a broken connection.
* Fixed the Setup window's firewall allowlist leaving out `auth.workos.com` and `captcha.claudeusercontent.com`, which browser sign-in to claude.ai or Claude Console can need. If you use either sign-in, copy the list again.

**v20.12914.0**

2026-12-31

Bundled Claude Code version: 2.1.358.

For administrators of SSH hosts: SSH helper version b1ed95ffed62b0c8bc4407649cafdd5df48a5df8. SSH host launcher contracts: 1 (sessions), 2 (plugin commands).

**General**

* Fixed some crashes on Windows when the computer is short of memory.
* Fixed some websites crashing each time they loaded in the built-in browser.
* Improved Claude Desktop on some Windows 10 computers with repeated blue screens: after 2 with stop code PAGE FAULT IN NONPAGED AREA within an hour, Claude starts in another way for 90 days, which may avoid a known cause. The Code tab's terminal and `!` commands don't work then.
* Fixed many regressions where one column repeats others, such as an intercept beside a column for each region, coming out wildly wrong without an error when Claude used numpy in tasks on your computer, most often on a Mac. Some still can, so check such results, also earlier ones, in another way.
* Fixed most cases of messages in a task on your computer getting lost when you pressed Stop before Claude had read them, or when the app crashed soon after you sent them.
* Fixed most cases of tasks on Windows losing a file that was only in the cloud, such as in OneDrive, or that was on a network drive when the connection dropped during a save.
* Fixed most cases of Claude removing Git's record of a worktree that another app, such as Claude Code, had made for a repository in a connected folder. Unfinished files there could be lost.
* Fixed Claude refusing a folder that you pick on a network drive when the drive drops for a moment.
* Fixed dictation hearing nothing when a MacBook's lid is closed and another microphone, such as a display's, is connected.

**Code**

* Fixed saving a folder's instructions also replacing your personal instructions for all projects if you had typed there by mistake. Claude Desktop now asks before a save removes most of them.
* Fixed most cases of files that you attached in cloud and SSH sessions getting lost when the app reloads or crashes before you send your message.
* Fixed most cases of Stop discarding an edit that you were making to a message you had just sent, and of edits being refused with "New messages came in" right after Stop.
* Fixed most cases of a message in a cloud session getting lost if you quit the app while its attached file was still uploading and you had typed or sent something else meanwhile. Its text is now back in the message box.
* Fixed sessions in a folder that isn't a Git repository still showing a pull request's branch after it was merged or closed.

**3P**

* Added `mcpFileMentionsEnabled`, off by default: if `true`, users can type @ in a chat or task on their computer to reference a file from Google Drive or Box, where `managedMcpServers` has them. What they type after @ goes to that service before they send the message.
* Added `builtinBrowserDataImportEnabled`, off by default: with `builtinBrowserEnabled` on, users can import another browser's cookies and, from Chrome-based ones, saved site data. Claude can use those sites signed in as them. Windows: only Firefox. Not available with the Enterprise Admin Console.
* Added `startDirectory` to `sshConfigs` entries: the folder on the SSH host where new Code sessions start. It begins with `/` or `~/`.
* Added Code sessions over SSH to Linux and macOS hosts for users who sign in with AWS IAM Identity Center or Google. They sign in on the host too, except with Claude Models on Google Cloud (Anthropic managed) and default scopes: Claude Desktop then sends its sign-in token to the hosts you allow.
* Added "Always ask" for the tools of your organization's connectors, where Auto mode is available: Claude then asks before every use, also in Auto mode.
* Added plugins from marketplaces that users add in the Claude tab to Code sessions on the same computer, also ones added before this update. Their hooks and programs then run there too. Some plugins stay in the Claude tab alone. To keep all out, limit marketplaces in Claude Code's managed settings.
* Added "Sync automatically" for plugin marketplaces that users add in the Claude tab, on by default for new ones. Plugins they haven't changed update about daily, with any new hooks and programs. `disableNonessentialTelemetry` keeps it off. So does `disableAutoUpdates`, which also stops app updates.
* Added forms from local MCP servers in `managedMcpServers`: if a server asks a question during a call, users can now answer it, though the first such call can fail. Each session that uses it then runs its own copy. If yours can run only once at a time, block the tools that ask in `toolPolicy`.
* Added a way to add files from a GitHub repository to a project on the user's computer, where your organization provides the built-in GitHub connector and `projectCoordinatorEnabled` is off. Sync now gets the newest version.
* Added reminders in tasks on the user's computer, where scheduled tasks are allowed: ask Claude to remind you or to check back later, and it goes on in the same task at that time. It does so later if it's still working or waiting for an answer there, or if Claude Desktop is closed.
* Added files and ready-made prompts from your organization's connectors to the + menu in the message box of chats and tasks on the user's computer, for connectors that offer them.
* Added an automatic safety check of what Claude saves to memory in the Claude tab. What fails it isn't saved. Each save is checked up to twice, which uses tokens of one of your most capable models. Where `skillScanningEnabled` is `true`, a memory that couldn't be checked isn't saved either.
* Added `claude.project.id` to the OpenTelemetry data of chats, tasks, and Code sessions in projects on the user's computer, to show each project's cost. Some also have `claude.project.name`: in `managedProjects`, chats and tasks always do.
* Added `custom3p_token_limit_reached`, a record that goes to your OpenTelemetry collector when a user reaches `inferenceMaxTokensPerWindow`, so that your system can alert you.
* Added Claude models by name to the model list in Setup, and in the Enterprise Admin Console for Amazon Bedrock outside the US. Those marked (global) let AWS process requests in any region. Names don't show for Bedrock Mantle, AWS GovCloud, or Vertex AI in a single region.
* Changed the built-in browser where `builtinBrowserDefaultDomainPolicy` is `block`: Claude can open sites in `builtinBrowserAllowedDomains` even if `allowedEgressHosts` leaves them out. Check that list before you update. To keep a site closed, remove it or add it to `builtinBrowserBlockedDomains`.
* Changed `inferenceModels`: if you put another model first, it now replaces most users' earlier picks, also for scheduled tasks on Default model. They can pick again. A newer model of the same family replaces only that family's picks. Projects and Code folders keep a model picked for them.
* Changed `inferenceModels`: a changed list now reaches a running Claude Desktop without a restart, unless a setting that needs one changes too. Running work keeps its model until it ends, even if that model was taken off the list.
* Changed the restart after `relaunchEnforcementHours` (24 if unset): it now waits up to 6 hours for uploads, imports, and Terminal commands, and up to 6 more while a Mac's keychain is locked, not counting sleep. Changed settings can apply that much later. With `0`, it won't wait for these.
* Changed the built-in Microsoft 365 connector: in Code, most tools that write, such as those that share or delete files, don't ask in Bypass permissions, or in Auto if Claude's safety check passes. Sending mail, Teams posts, and calendar changes still ask. To keep asking, use `ask` in `toolPolicy`.
* Changed a Microsoft 365 server you host: in chats and tasks, Claude reads mail, calendars, Teams chats, and files without asking if its `managedMcpServers` entry is named Microsoft 365 or `m365`, also with `-`, `_`, or other capitals. To have Claude ask, set those tools to `ask` in `toolPolicy`.
* Changed Slack drafts in chats and tasks on the user's computer: outside Auto mode, Claude now saves a draft in the user's own Slack without asking. Sending still asks. To have Claude ask, set `slack_send_message_draft` to `ask` in `toolPolicy`.
* Changed what happens when a user reaches `inferenceMaxTokensPerWindow`: Claude now finishes the message it's writing and the steps in it, then stops, so usage can go somewhat over the limit. Claude still stops at once over SSH, in WSL, with a message waiting, or with work running in the background.
* Changed where users pick the permission mode of a task: it's now in the message box's + menu, under Permission mode, no longer in a row under the box. An icon beside + shows any mode but Auto. This holds where your organization allows Auto or Skip all approvals.
* Changed projects on the user's computer: the model picked in the message box on a project's page is now remembered for new work there, and other chats keep theirs. Effort and Thinking are now kept for each model.
* Changed archived projects where `projectCoordinatorEnabled` is on: archiving now stops running work. Users can still read the project's chats and tasks, also in projects archived earlier, but have to unarchive the project to go on with them.
* Changed sign-in where a Mac's keychain or Windows' secure storage can't be opened: it now works until the user quits Claude. Until then, some features don't work, work over SSH can end, and the built-in browser lacks its saved sign-ins. On a Mac, try Restart Claude first: the keychain may then open.
* Fixed the start page showing "Configuration may need attention" to users for problems in device policy that only IT can fix, such as HKCU settings ignored because HKLM holds any value. Those settings still aren't applied: the log and the diagnostic report name them.
* Fixed task titles and Claude in Chrome failing behind gateways that stream every reply unless the request says not to.
* Improved plugins from your organization's Git marketplaces: they now install on computers without Git, unless the marketplace's `credentialKind` is `userGit`. On those computers, files kept in Git LFS arrive only as placeholders.

**v20.10192.1**

2026-12-29

Bundled Claude Code version: 2.1.358.

For administrators of SSH hosts: SSH helper version b1ed95ffed62b0c8bc4407649cafdd5df48a5df8. SSH host launcher contracts: 1 (sessions), 2 (plugin commands).

**General**

* This is an update to 20.10192.0. The notes of 20.10192.0 apply to it too.

**v20.10192.0**

2026-12-29

Bundled Claude Code version: 2.1.358.

For administrators of SSH hosts: SSH helper version b1ed95ffed62b0c8bc4407649cafdd5df48a5df8. SSH host launcher contracts: 1 (sessions), 2 (plugin commands).

**General**

* Fixed unsent drafts and some settings being lost at every launch on some Windows PCs where Claude is installed on a second drive.
* Fixed many commands failing in tasks when Claude's workspace ran out of memory.
* Improved pasting from Word, Excel, PowerPoint, and web pages: symbols such as μ now stay right in many more cases. Some pastes can still change them, for example 25 μg into 25 mg, so check units and doses.
* Fixed most cases in which editing or retrying a message in a task dropped another message that you had sent just before or after it.
* Fixed most cases of messages that waited for Claude being lost when you archived a task on your computer and brought it back. They now show as "Failed to send", with Retry.
* Improved Try again after an error or a crash in a task on your computer: Claude is now told not to repeat what it had already finished, such as a message that it had posted.
* Fixed tasks on your computer losing a folder for good when its disk wasn't connected as Claude Desktop started. If a task has already lost one, add the folder again.
* Fixed scheduled tasks losing a new time that you saved just as they ran, and instructions that Claude changed while you were editing only the name, time, or model.
* Improved pages that crash in the built-in browser: more tabs now say so instead of staying white, and Reload then brings back what you had typed in many forms.
* Improved commands that run out of time in a task: Claude now sees what they had printed until then.

**Code**

* Fixed the app sometimes closing on Windows when Claude stopped a shell command.
* Fixed programs with a window that Claude had opened on Windows, such as Notepad with unsaved text, closing without asking when Windows restarts, shuts down, or signs out.
* Fixed some forms being sent twice when Claude went on in the built-in browser while the next page was loading.
* Fixed Claude not trying again by itself after a lost connection if you had sent a message while it was working.

**3P**

* Added `builtinBrowserSignInCodesEnabled`, off by default and not in the Enterprise Admin Console. If `true`, Claude can find a one-time sign-in code in connected apps, such as email, and offer it in the built-in browser. The user approves each one. The code stays in the chat and its logs.
* Added `deniedModels`, which turns off single Claude models or a whole family, such as `opus`, in Claude Desktop, even if your model list has them. All others stay available. It doesn't cover the Microsoft 365 add-in or Claude Code in a terminal.
* Added `incognitoChatsEnabled`, off by default. If `true`, users can start chats that stay out of their history, memory, search, and your telemetry. On the user's computer, Claude deletes them when it quits or, after a crash, when it next starts. Your model provider still gets what they send.
* Added `locationMetadataEnabled`: if it's `false`, Claude isn't told a user's time zone. Otherwise, each user can turn this off in Settings > Privacy. In sessions on the user's computer, Claude can still read the computer's clock.
* Added `rateChatsEnabled`: set it to `false` to remove the Good response and Bad response buttons under Claude's replies. Your telemetry collector still gets the app's other events.
* Added `managedProjects`: ready-made projects with instructions for Claude. Each user gets a copy, and your later changes reach only the copies that users haven't changed.
* Added Interactive content (`mcpAppWidgetsEnabled`), off by default. With it, Claude can answer with a chart, quiz, or other card, and with pictures if web search uses Brave (allow `imgs.search.brave.com`). OpenTelemetry leaves the cards out. Connectors' widgets show either way.
* Added fast mode to the Code tab: faster output at the same model quality, for a higher price. To offer it, set `supportsFastMode` on models in `inferenceModels` for which your provider has it: on the Claude API, a gateway, or, for some models and regions, Vertex AI.
* Added two ways to sign users in to remote `managedMcpServers` connectors without a Connect press: `oauth.autoConnect` by their Windows sign-in, and `oauth.enterpriseManaged` by your identity provider, such as Okta. If the entry lacks a setting that these need, the connector isn't loaded.
* Added tasks, without a shell, where Claude Desktop was installed with the older Windows installer (.exe). New conversations there are now tasks, so `taskSessionRetentionDays` deletes them, not `chatSessionRetentionDays`.
* Added live artifacts, web pages that Claude saves, to Code sessions on the user's computer, also where you turned tasks off. Claude can find, change, and make them there. To turn them off, set `liveArtifactsEnabled` to `false`.
* Added auto-continue at your token limit: a Code session that the limit stopped goes on by itself when the limit resets, if that is within 24 hours. To keep this off unless a user turns it on, set `autoContinueAtUsageLimit` to `false` in Claude Code's managed settings.
* Added an offer from Claude to turn steps that you often repeat into a skill, unless `skillCreationEnabled` is `false`. When Claude suggests a plugin, its reply now waits up to ten minutes for Add or Not now, and then can use the skills of a plugin that you add.
* Changed "Trust bootstrap-delivered settings" in Setup to a menu: Not set, Trust, or Ask each user. If you want users to be asked, pick Ask each user and export the profile again.
* Changed `allowedWorkspaceFolders` and `allowedPluginMcpServers` in Setup and the admin console: when you remove the last entry, the list now allows none. To allow all, pick Not set.
* Changed Skip all approvals where the Enterprise Admin Console manages Claude Desktop: in tasks, it now also covers Claude in Chrome. Where `autoModeEnabled` is `true` and the model supports Auto mode, Claude no longer asks about most websites.
* Changed the built-in browser in Code sessions on your computer: it now keeps you signed in to websites after you quit Claude, and shares those sign-ins with your tasks. To stop this, set Keep cookies to Until quit, still the default in HIPAA-ready organizations.
* Changed "Always allow" in Code sessions over SSH: for tools of your `managedMcpServers`, it can now last for later sessions on that host. To prevent this, set `mcpPersistentAlwaysAllowEnabled` to `false`.
* Changed web search results and sources to show each site's icon, which the app gets from Google by the site's main domain. `disableNonessentialServices` turns the icons off, along with connectors' widgets and other services.
* Changed security scans (`skillScanningEnabled`) to cover plugins that people upload. Skills with compiled Python or Node libraries can now be saved, with a caution. Most Office files and databases no longer bring a caution.
* Changed `Remove-ClaudeUserData.ps1`, the script for returned Windows devices: it now also deletes third-party data where an earlier .exe install was removed, and data that Claude Setup had put aside. Get the new script, and run it again on devices that had such an install.
* Changed `mcpFileUploadsEnabled`: where it is `true`, Claude can now also attach files to Gmail messages and save files to Google Drive. It can save to OneDrive and SharePoint if you host the Microsoft 365 connector yourself.
* Fixed tools that a plugin packs as an MCP bundle (`.mcpb` or `.dxt`) not reaching Claude. To keep them off, set `isLocalDevMcpEnabled` to `false`, which stops other local servers too. Where tasks run on the user's computer, `isDesktopExtensionEnabled` set to `false` (not just unset) is enough.
* Fixed `otlpResourceAttributes` being ignored when one value was a number, `true`, or `false` without quotes. They count now, so check what yours hold. Also fixed an `otlpEndpoint` that ends in `/v1/logs` sending session telemetry to a wrong address.
* Fixed artifacts that are still in use being deleted with the chat that made them when your chat retention period ends. They now stay until nobody has changed or opened them for that long.
* Fixed messages that waited for Claude in a task being lost when a user reached your token limit. They now show as not sent, with Retry. Unsent messages in tasks now stay on the computer for up to 37 days, not 7, in some cases even after the task is deleted.
* Fixed sign-ins to Claude and to connectors being refused on Linux when the system keyring is missing or locked. They last until you quit Claude.
* Fixed your changes in the folders of a marketplace's plugins being lost at the next start after you removed another of its plugins. An update of the marketplace still replaces them, so keep a copy of your changes elsewhere.
* Fixed "Merge into existing" deleting an imported project's instructions: they now wait in the project for your review. Also fixed imports changing characters in instructions, such as 10⁶ into 106. Check the instructions of projects you imported earlier.
* Fixed Slides closing after long typing on a slide with a large picture, and some drawings in Design being lost after Claude edited them.
* Improved "Select all" in Recents: after a search, it now takes fewer chats that only nearly match. It can still take some, for example when you search for "§ 6" or "5 %", so check the list before you delete.
* Fixed scheduled tasks being skipped when they came due just after your computer woke up, before your organization's sign-in server could be reached.

**v20.3155.2**

2026-12-28

Bundled Claude Code version: 2.1.358.

For administrators of SSH hosts: SSH helper version b1ed95ffed62b0c8bc4407649cafdd5df48a5df8. SSH host launcher contracts: 1 (sessions), 2 (plugin commands).

This is an update to 20.3155.1. The notes of 20.3155.1 apply to it too.

**v20.3155.1**

2026-12-24

Bundled Claude Code version: 2.1.358.

For administrators of SSH hosts: SSH helper version b1ed95ffed62b0c8bc4407649cafdd5df48a5df8. SSH host launcher contracts: 1 (sessions), 2 (plugin commands).

These notes also cover 20.3155.0, published earlier the same day.

**General**

* Removed the separate Claude Design window. Links to Claude Design now open the Design page in Claude's main window, or in your browser.
* Fixed a crash on some Ubuntu 26.04 computers when a confirmation or notice opened.
* Fixed a message with a picture being lost from a task on your computer when you quit Claude before Claude had read it. The message now stays in the task, with Retry.
* Fixed Claude Desktop quitting when a page in the built-in browser tried to open another app, and a cause of the app freezing on busy computers while a page was open there.
* Fixed Claude's clicks in the built-in browser sometimes pressing the wrong button or option, and its screenshots timing out on Windows and Linux while it worked in several tabs with the browser closed.
* Fixed tabs in the built-in browser closing, with what you had typed in them, when you closed the tab that had opened them.
* Fixed crashes on macOS when the @ menu listed open windows, when you tapped the Touch Bar's emoji button with no text field selected, and when the app ran out of memory during a task.
* Fixed more cases of replies stopping, and of the app closing, on Windows when the computer is almost out of memory.
* Fixed several causes of the app freezing on Windows, for example just after launch, or while the disk is busy with a backup.
* Fixed some desktop extensions working in chats but timing out in tasks and Code sessions.
* Fixed some files from tasks not being saved to Downloads while a backup program or virus scanner was using them.

**Code**

* Changed what SSH hosts need: Claude Code 2.1.358. The SSH helper is the same as in 19.39161.1. If you install Claude Code on SSH hosts yourself, or serve it from your own mirror, add this version before computers update. Until you do, sessions on those hosts might not start.
* Fixed more cases of messages to SSH sessions being lost: when you sent one just as the session reconnected, or just before the server restarted.
* Fixed open SSH sessions keeping the old version of a plugin after you updated it on your computer, and not knowing a skill that you had just saved. They now usually take it up with your next message, but not while a background task runs.
* Fixed SSH sessions not reopening when you quit the app and soon start it again, and sessions behind a jump host staying disconnected after the jump host can be reached again.
* Fixed the Code tab sometimes freezing on Windows after you leave a terminal.
* Fixed two ways to lose files when you archive a Code session: "Archive session" didn't list a file that you had just edited, and after Undo, `.env` and other ignored files could disappear from the session's worktree.
* Fixed your `WorktreeRemove` hook deleting an unpushed Git repository in an ignored folder of the worktree when you archive or delete a local session. The app now keeps such a worktree, doesn't run the hook, and tells you.

**3P**

* Added `artifactsDeviceAccessEnabled`, off by default. If it's `true`, a live artifact can ask each person for the camera or microphone, and it can save what it captures or send it to Claude. On Windows, the camera works once the app has restarted.
* Added `skipApprovalsEnabled`, off by default. If it's `true`, people can pick "Skip all approvals" for tasks: Claude then uses tools, edits files, and fetches web pages without asking, which can put organizational data at risk. Tools that you blocked or set to `ask` stay that way.
* Added a question for people who open Claude for the first time on a computer: what kind of work do they do? If you set up a connector, a plugin, or a marketplace, a guided setup then runs as their first task, which uses tokens at your model provider. No setting turns this off.
* Added a reminder in the Setup window to check your own Google OAuth client. Google now refuses clients that aren't marked for AI agents, and people then can't sign in to your Google connectors. Mark yours in the Google Cloud console.
* Added Good response and Bad response under Claude's replies in the Claude tab, where `otlpEndpoint` is set. Ratings and typed comments go to your collector, whatever `otlpContentCapture` says. To remove the buttons, set `otlpDesktopLogLevel` to `off`, which also stops export of the app's events.
* Added memory to chats outside projects, also to ones begun earlier, except in Claude for Government. People can turn it off in Settings, or for a new chat in its + menu. To turn memory outside Code off for everyone, use the new Memory switch in Setup, or add `mcp__memory` to `disabledBuiltinTools`.
* Added settings for single plugins: if an `allowedPluginMarketplaces` entry sets `installationPreference` to `by_plugin`, its `plugins` can set each to `available`, `auto_install`, `required`, or `not_available`. Update all devices first: older versions, and terminal Claude Code, ignore the entry.
* Added slide decks and designs to local Code sessions, with `/design` and `/slides`, where `artifactsEnabled` is on with `artifactsDesignEnabled`, `artifactsSlidesEnabled` or both. Claude asks before it saves one. Small changes to one that it saved in the same session don't need another approval.
* Added tasks, without a shell, on most computers that can't run Claude's virtual machine. Scheduled tasks now run there. New conversations there are now tasks, so `taskSessionRetentionDays`, or its older name `coworkSessionRetentionDays`, deletes them, not `chatSessionRetentionDays`.
* Added to `allowedEgressHosts`: `{"host":"*","tools":["WebFetch"]}` lets chats and tasks open public pages, and `{"host":"$packageManagers","surfaces":["claude","code"]}` lets commands reach GitHub, npm and such. Without a plain host, `"none.invalid"` keeps the rest closed. Update all devices first.
* Added videos from YouTube, Vimeo, Loom, and Google Drive to artifacts such as slide decks. They load straight from each site. To turn them off, set `artifactsEmbeddedVideosEnabled` to `false`. They are off under HIPAA, with `disableNonessentialServices`, and by default in Claude for Government.
* Changed `disabledBuiltinTools`: one entry, `mcp__session_info__conversation_search`, now keeps Claude from searching, listing, and reading a person's other chats and tasks. A project's main chat can still read its threads. Update all devices before you remove other `mcp__session_info` entries.
* Changed how far behind SSH hosts can be, until an update in January: if you can't add Claude Code 2.1.358 yet, 2.1.345 or later still works through your own launcher, and 2.1.347 or later in the folder for `sshHostProgramsPreinstalled`. Your own mirror needs 2.1.358.
* Changed new Code sessions over SSH and in WSL: Claude Code can now start there as soon as a person types in a trusted folder. So hooks and MCP servers can run there, and the host gets your provider's credential, even if nothing is sent.
* Changed read-only tools of Microsoft 365 and some other known connectors, such as Slack and Linear: in chats and tasks, they run without asking. To have Claude ask, set the tool to `ask` in `toolPolicy`. `mcpPersistentAlwaysAllowEnabled: false` does it for all, but also ends saved approvals.
* Changed skill scanning (`skillScanningEnabled`): people can now save skills that contain Office files, most kinds of programs, and most archives other than .zip. If the scan passes such a skill, people see a caution on it.
* Changed tasks where `builtinBrowserEnabled` is `true`: when no connector can do a step, Opus, Sonnet, and Haiku 5.5 and later now do it on the app's site in the browser. To keep Claude off a site, add it to `builtinBrowserBlockedDomains`.
* Changed the built-in browser where `builtinBrowserDefaultDomainPolicy` is `block`: an allowed page can now load scripts and images from other sites and send them data. To limit that, list the hosts you allow, with your allowed sites, in `allowedEgressHosts`. Claude's commands can reach them too.
* Changed the charts and diagrams that Claude draws: they can now load libraries, maps, and fonts from cdnjs, jsDelivr, unpkg, esm.sh, and Google Fonts, if `allowedEgressHosts` is `*` or lists those sites.
* Changed the OpenTelemetry data of tasks: all tasks on a computer now share one `user.id`, instead of one for each task, so counts of users can fall.
* Improved Auto mode in the Code tab on Windows: its safety check now decides on deletes in Git Bash that don't spell out what they remove, such as `cd out && rm -rf *`. Claude used to refuse them, and still does where a deny or ask rule covers files or Bash commands.
* Fixed Claude being unable to renew your sign-in until a restart after the network dropped during a renewal.
* Fixed Claude sometimes repeating a connector's action, such as filing a ticket, when the connector was only slow to answer.
* Fixed connectors staying signed out after their sign-in server refused a renewal by mistake. Claude now tries the renewal again by itself, first after 15 minutes. Until it works, people can also sign in again.
* Fixed some connectors' interactive apps staying blank or failing to load data from their own server. In tasks, an app now shows as soon as its call is allowed, so one that waits for a person's answer can be used.
* Fixed tasks losing the answers that you had picked on Claude's question card when you then sent a file or a comment, and losing an earlier message, which Send now or Stop had cut short, when you pressed Retry or Edit on a later one.

**v20.3155.0**

2026-12-24

Bundled Claude Code version: 2.1.358.

For administrators of SSH hosts: SSH helper version b1ed95ffed62b0c8bc4407649cafdd5df48a5df8. SSH host launcher contracts: 1 (sessions), 2 (plugin commands).

The notes of this release are under 20.3155.1.

**v19.56994.1**

2026-12-22

Bundled Claude Code version: 2.1.355.

For administrators of SSH hosts: SSH helper version b1ed95ffed62b0c8bc4407649cafdd5df48a5df8. SSH host launcher contracts: 1 (sessions), 2 (plugin commands).

These notes also cover 19.56994.0, which some computers got first. It had Claude Code 2.1.354.

**General**

* Improved starting on Windows 10 computers that show a blue screen when Claude opens: after one, Claude starts in another way, which makes a repeat less likely. Started that way, the Code tab's terminal and `!` commands don't work.
* Fixed a message getting lost when a task couldn't start, for example after an expired sign-in, and you sent another message instead of trying again. Claude now gets both.
* Fixed a task's newest files being lost on Linux when the app crashes, or when you log out or shut down with the app open.
* Fixed commands that Claude runs in the Claude tab on macOS sometimes losing the end of their output.
* Fixed local MCP servers being restarted, and losing what they held in memory, after they printed a JSON log line.
* Fixed local MCP servers not starting on Windows when an installer or a setup guide adds them to Claude's previous data folder. If one added before this update still doesn't start, add it in Settings > Developer. This fix doesn't apply to third-party deployments.
* Fixed new network connections in the Claude tab's tasks sometimes hanging for up to a minute, and slow downloads there on Windows.
* Fixed shortcuts such as ⌘V, ⌘A and ⌘Z doing nothing on the first press right after typing with macOS's Korean or Vietnamese keyboard.
* Fixed sign-in and other Claude links doing nothing on Windows when other software adds a command-line option to the app.
* Fixed tasks failing to start on Windows when the server of a mapped network drive doesn't respond, for example while a VPN is off. Claude's workspace now starts without that drive.
* Fixed zip archives that the Claude tab's tasks make on macOS containing empty copies of files that iCloud Drive, Google Drive or OneDrive had not downloaded. Claude now gets an error for those files, and the archive leaves them out. To include them, download them first.

**Code**

* Changed how Claude starts long jobs in local Code sessions on Windows, so that automatic updates wait for them instead of ending them.
* Changed what SSH hosts need: Claude Code 2.1.355. The SSH helper is the same as in 19.39161.1. If you install Claude Code on SSH hosts yourself, or serve it from your own mirror, add this version before computers update. Until you do, sessions on those hosts might not start.
* Changed SSH sessions to load the same plugin skills as sessions on your computer. If a plugin's marketplace entry lists only some of its repository's skills, the others may no longer load on SSH hosts. To get one back, install a plugin that lists it.
* Fixed charts and buttons not working in HTML pages opened from outside the session's folder, such as Downloads. They now run the scripts inside the page in the built-in browser, without web access. If a page needs the web, press "Load web content".
* Fixed messages to SSH sessions sometimes being lost when the connection dropped, or when you quit the app or pressed Stop before Claude had read them.
* Fixed SSH sessions sometimes staying disconnected after an overnight update, after the network came back on Windows, or while macOS or Windows wrongly reported the computer as offline.

**3P**

* Added `strictPluginOnlyCustomization`: `["mcp"]` keeps out MCP servers from users' and repositories' Claude Code files. A server in `managedMcpServers` does the same, but only until January 6, 2027, at the earliest. To keep them out after that, update all devices to 19.56994.1, then set this key.
* Added crash recovery for local Code sessions: if the app crashes while Claude is working, Claude continues when you reopen the session. It may repeat the step that the crash cut off, and it uses your model provider without asking first.
* Added each person's own limits at your model gateway to Settings > Usage, and a notice near one, where people sign in through your identity provider or a credential helper. Your gateway has to answer `GET /api/oauth/usage`.
* Added search of your earlier chats: Claude reads one when you refer to it. "Search and reference chats" in Settings turns it off. Admins can add `mcp__session_info__list_sessions` and `mcp__session_info__read_transcript` to `disabledBuiltinTools`, which turns off projects' main chats too.
* Changed Amazon Bedrock and Vertex AI with a base URL at Amazon's or Google's own host, such as a VPC endpoint: Claude Code's tool search and other experimental betas are now on, as without a base URL. On Bedrock, this also shortens long pauses. To turn them off, set `toolSearchEnabled` to `false`.
* Changed file transfers with managed MCP servers, if you turned them on: Claude asks once per server before the first file it sends, and before the first it saves. Until a user approves, a scheduled task moves no files. Claude can now send files of up to 499 MB and save files of up to 500 MB.
* Changed HTML files in the Code tab's Files pane: they now open as a preview, which runs their scripts. Users can turn this off in the pane's menu. Admins: `disableRemotePreviewScripts` keeps the scripts off for SSH and WSL files, and `disableNonessentialServices` turns off previews of local files.
* Changed live artifacts: a page no longer asks before it first uses Claude. Its requests count toward your organization's usage, and the app still limits how many it sends. To stop artifacts from using Claude, set `artifactsClaudeEnabled` to `false`.
* Changed local Code sessions to apply the hooks and restrictions saved in your Admin Console's Claude Code settings, unless a computer's own Claude Code managed settings keep them out. If the console sets `allowManagedHooksOnly`, hooks of plugins from Claude Desktop stop: add them to the console.
* Changed slide decks and designs: in Manual mode, a task asks before it makes one and before it first saves it, and no longer at each later save. Scheduled tasks can now make and save them without asking.
* Changed tasks: Claude Code can now start while a person types, as in the Code tab. So plugin hooks, an AWS profile's `credential_process`, and the `otlpHeadersHelper` script can run even if nothing is sent.
* Changed the pictures of pages that Claude takes in the built-in browser, where `builtinBrowserEnabled` is on: they are larger, so Claude reads small text better. Pictures of wide pages use more tokens, which your model provider bills.
* Changed the Setup window's macOS and Windows exports, and the policy templates: a setting with a newer name, such as `allowedEgressHosts` for `coworkEgressAllowedHosts`, now appears under both. Keep both values the same: versions before 19.28495.0 read only the old name.
* Changed where Auto mode starts, if `autoModeEnabled` is `true`: new scheduled tasks, and projects with a main chat, now start in Auto mode. There, its safety check decides on most actions in place of a person. Projects and tasks keep a mode that a person picked.
* Improved the Code tab: Claude briefly answers a message that you send while it works, which adds one model call for each. A session can also open in a window of its own, with its own sidebar and split view.
* (breaking) Removed `chatAdvancedFileAnalysisEnabled`, which `desktopHome` replaced. Versions from 4.16336.0 on have ignored it since December 17, 2026.
* Fixed a warning that your organization's policy may not be fully applied, which stayed even when a Claude Code policy helper returned every limit. It now names the limits that are missing.
* Fixed Claude and artifacts failing to open email attachments through Google's Gmail connector. If your firewall allows only listed hosts, add `gmail.googleapis.com`. If the connector's `toolPolicy` allows only listed tools, add `download_gmail_attachment`.
* Fixed every call to a remote MCP server in `managedMcpServers` failing after the server restarted, and one server that never finishes an answer keeping the others from Claude. Servers on version 0.17.0 or older of the Java MCP SDK now connect too.
* Fixed many Code sessions and tasks failing to start after a Mac had been asleep, where people sign in through your organization's gateway or identity provider. Claude now renews that sign-in sooner, and waits up to 30 seconds for it.
* Fixed models not loading, and messages failing, when a gateway takes 10 to 30 seconds to list its models.
* Fixed the Setup window's firewall allowlist missing `release-assets.githubusercontent.com`. Python-based desktop extensions and local MCP servers download their Python runtime from there. If your firewall allows only listed hosts, add it.

**v19.56994.0**

2026-12-22

Bundled Claude Code version: 2.1.354.

For administrators of SSH hosts: SSH helper version b1ed95ffed62b0c8bc4407649cafdd5df48a5df8. SSH host launcher contracts: 1 (sessions), 2 (plugin commands).

The notes of this release are under 19.56994.1.

**v19.39161.8**

2026-12-28

Bundled Claude Code version: 2.1.354.

For administrators of SSH hosts: SSH helper version b1ed95ffed62b0c8bc4407649cafdd5df48a5df8. SSH host launcher contracts: 1 (sessions), 2 (plugin commands).

This is an update to 19.39161.7. The notes of 19.39161.7 apply to it too.

**v19.39161.7**

2026-12-21

Bundled Claude Code version: 2.1.354.

For administrators of SSH hosts: SSH helper version b1ed95ffed62b0c8bc4407649cafdd5df48a5df8. SSH host launcher contracts: 1 (sessions), 2 (plugin commands).

**General**

* Added support for Claude Opus 5.6 and Claude Sonnet 5.6. On third-party deployments, Claude Sonnet 5.6 works best with this version, so update before people choose it.

**Code**

* Changed what SSH hosts need: Claude Code 2.1.354. The SSH helper is the same as in 19.39161.1. If you install Claude Code on SSH hosts yourself, or serve it from your own mirror, add this version before computers update. Until you do, sessions on those hosts might not start.

**3P**

* Changed `opus` to mean Opus 5.6 and `sonnet` Sonnet 5.6 with all providers and most gateways. They keep older models with Amazon Bedrock in Europe, Japan and Australia where AWS has the new ones only as `global.`, and with Bedrock Mantle while it lacks them. To choose, set `anthropicFamilyTier` on an `inferenceModels` entry. A list of only older versions is unaffected.
* Changed new Amazon Bedrock sessions in the US to start on Opus 5.6 where people sign in with AWS and `inferenceModels` is unset. To choose the models yourself, list them in `inferenceModels`.
* Changed new sessions with no saved model where `inferenceModels` is unset and the provider gives no model list, as with Vertex AI, Bedrock Mantle, Foundry and some sign-in methods: they start on what `opus` now means, or `sonnet` with Foundry. To keep an older model, list it in `inferenceModels`.
* Changed new Amazon Bedrock sessions with no saved model, where `inferenceModels` is unset and the app gets AWS's model list: they start on a current model with a geographic profile, such as `eu.`, before one with only `global.`. To start on a `global.` model, list it first in `inferenceModels`.
* Fixed long replies on Foundry, Vertex AI and Claude Models on Google Cloud (Anthropic managed) being cut off after 5 minutes while the provider was still working on them.
* Fixed switching models failing, and Auto mode blocking a command, when your provider's sign-in token had expired. Claude now renews the token first, if it can.

**v19.39161.4**

2026-12-18

Bundled Claude Code version: 2.1.353.

For administrators of SSH hosts: SSH helper version b1ed95ffed62b0c8bc4407649cafdd5df48a5df8. SSH host launcher contracts: 1 (sessions), 2 (plugin commands).

**General**

* Changed tasks on your computer on Windows: when you ask Claude to use a folder on a mapped network drive, it now asks you to allow that folder, once per task. Before, you had to choose the folder in a picker yourself.
* Fixed downloads being lost on macOS when they started while a Save dialog or another dialog was open. They now ask where to save after that dialog closes.
* Fixed Claude sometimes closing when you add a passkey, and some web pages crashing in the built-in browser, on Windows. The passkey might still not be added.
* Fixed quick write treating Chrome as a private window when you have more than one profile. It can now ask to read the page, draft text for Google Docs, and clean up dictation. This doesn't apply to third-party deployments.

**Code**

* Added to each session window: its own sidebar for switching sessions, its own split view, and a name and a color that you can choose. To open a session window, choose File > New Window. Third-party deployments don't get these additions in this version.
* Added a way to reopen a session window that you just closed, with its sessions and layout: in the Code tab, press Cmd+Shift+T (Ctrl+Shift+T on Windows and Linux). Third-party deployments don't get this addition in this version.
* Changed what SSH hosts need: Claude Code 2.1.353. The SSH helper is the same as in 19.39161.1. If you install Claude Code on SSH hosts yourself, or serve it from your own mirror, add this version before computers update. Until you do, sessions on those hosts might not start.
* Fixed Claude's `find` commands on macOS and Linux deleting files in folders that the command was meant to skip. A command with both `-prune` and `-delete` now stops and deletes nothing.
* Fixed every command in a session waiting for very slow login files, such as `~/.zprofile`, on macOS and Linux. Now usually only the first commands wait. In sessions with the sandbox on, every command still waits.

**3P**

* Fixed Claude sometimes restarting work that you had stopped in the Code tab, when a background task finished or a message that you had queued was sent. Claude now offers to resume that work instead, unless your message asks for it.

**v19.39161.1**

2026-12-17

Bundled Claude Code version: 2.1.352.

For administrators of SSH hosts: SSH helper version b1ed95ffed62b0c8bc4407649cafdd5df48a5df8. SSH host launcher contracts: 1 (sessions), 2 (plugin commands).

These notes also cover 19.39161.0, which some computers got first. It had Claude Code 2.1.351.

**General**

* Changed tasks and scheduled runs on your computer that a quit, an update, or a crash cut off: if it was within the last 24 hours, they now continue when Claude starts again or when you open them. To end a task for good, press Stop.
* Deprecated connections from commands in chats and tasks to servers that support only the original Diffie-Hellman (DH) or a DSA key. They can stop as early as January 4, 2027, and so can `git` over SSH with Azure DevOps and AWS CodeCommit. Use `https://` URLs there.
* Fixed a message that you sent while Claude was working getting lost if Claude stopped before reading it. It now stays in the conversation, with Retry.
* Fixed artifacts coming back empty, without what you had typed or drawn in them, after you opened them from the sidebar or looked at another page for a short time.
* Fixed Change location in Settings overwriting files that have the same name in the new folder. They now go to a "Replaced files" folder there.
* Fixed more crashes, and lost sign-ins, on Windows when the computer is short of memory for a moment.
* Fixed new sessions and settings not being saved, and high CPU and memory use, on some Windows computers where Claude's data folder is a link to another folder. This fix doesn't apply to third-party deployments.
* Fixed conversations on Windows losing messages when antivirus or backup software briefly locks the conversation's file.
* Fixed some MCP servers losing their tools after a short network loss.
* Fixed some desktop extensions never starting, and local connectors that run on your own Node.js, such as those started with `npx`, failing to start where a company's network inspects encrypted traffic.
* Fixed tasks failing to start, and losing their attached files, when you had to approve a security check first.
* Fixed the app freezing on macOS when a notification arrived while the system was slow to respond.

**Code**

* Added "Find missing sessions" to the page that lists all your Code sessions: it brings back sessions on this computer that disappeared from the list.
* Added to SSH and WSL sessions: moving a session that has no worktree to another folder, with Change folder… or `/cd`, and answering questions that MCP servers ask you. WSL sessions also get Add folder and `/add-dir`.
* Changed what SSH hosts need: Claude Code 2.1.352 and the SSH helper version that begins with b1ed95ffed62. If you install these on SSH hosts yourself, or serve them from your own mirror, add both before computers update. Until you do, updated computers might not start or reach SSH sessions there.
* Deprecated older SSH methods: from January 4, 2027, Claude may not connect to hosts that offer only `diffie-hellman-*` key exchanges or need a DSA key. From February 1, its built-in SSH client, used on some Windows computers, may drop `ecdh-sha2-nistp256` and `curve25519-sha256`.
* Fixed some Code sessions staying stopped after the app quit or updated: the app no longer stops at four interrupted sessions, and scheduled runs and sessions started from another device now continue too.
* Fixed a session's worktree being removed, or given to a new session, when you archived or deleted the session while Claude Code still ran there in a terminal. Archiving an SSH or WSL session also no longer deletes a repository in a Git-ignored folder of its worktree.

**3P**

* Added `codeModeWithSandboxEnabled`, off by default: `true` lets people on cloud providers use Code Mode (experimental) where you require the Code sandbox. Claude's scripts then run outside that sandbox. If Claude Code's managed settings require one too, set `sandbox.allowCodeMode` to `true` there.
* Added to the built-in Microsoft 365 connector: finding SharePoint sites (`sharepoint_find_site`), searching for flagged email, and marking email read or unread where `scope` includes `Mail.ReadWrite`. Nine of its tools ask again after an earlier "Always allow", also in scheduled tasks.
* Added a permission prompt in the Code tab when Auto mode blocks a command, so that people can allow it. Scheduled runs don't ask.
* Added file uploads to the built-in browser in the Code tab, where `builtinBrowserEnabled` is on: Claude can put a file from the computer into a web page's upload field. In Auto, most go without asking, even files from outside the session's folder. To limit the files, set `allowedWorkspaceFolders`.
* Added a Delete folder button to archived SSH sessions, on installs without the Admin Console: after the person confirms, the host's `WorktreeRemove` hook deletes the folder that its `WorktreeCreate` hook made, with everything in it.
* Added a warning from December 21, where `coworkEgressAllowedHosts` lists hosts and you don't use the Admin Console: commands in chats and tasks may stop connecting to older servers. It shows even if yours are new. To hide it until its last day, set `disableConfigDeprecationWarnings` to `true`.
* Changed Auto in the Claude tab: its safety check, not an approval card, now decides on most write tools of built-in connectors, also in scheduled tasks. Microsoft 365 tools that send messages or change events still ask. To keep the card for another tool, set it to `ask` in `toolPolicy`.
* Changed Manual mode in the Claude tab on Amazon Bedrock (except Sonnet 4.5, Opus 4.1, and older models), Vertex AI, Foundry, Claude Platform on AWS, and Claude Models on Google Cloud (Anthropic managed): your provider now checks shell commands, even with Auto mode off, and flagged ones don't run.
* Changed Code sessions that a quit or update interrupted: they now continue at the next launch without anyone opening them, as tasks do too. So work can run on your model provider with nobody at the computer. To prevent that, people press Stop before they quit.
* Changed how many subagents a session can run at once: 64, or 32 with 4 GB of memory or less. It was 20, so large jobs can cost more or hit rate limits. To set a limit, use `CLAUDE_CODE_MAX_CONCURRENT_SUBAGENTS` under `env` in Claude Code's managed settings. If it's your first managed setting, also set `parentSettingsBehavior` to `"merge"` to keep Desktop's policy. On Windows, if people use WSL sessions, also set `disableWslSessions` to `false` in machine policy.
* Changed when Claude summarizes long conversations with Claude Sonnet 5.5 and Claude Haiku 5.5 in the Claude tab: now at about 467,000 tokens, which costs less.
* Changed Code tab commands where a hook or plugin reads results: a command can move to the background after a minute, and `PostToolUse` hooks then miss its output. To stop all background work, set `CLAUDE_CODE_DISABLE_BACKGROUND_TASKS` to `1` under `env` in Claude Code's managed settings. If it's your first managed setting, also set `parentSettingsBehavior` to `"merge"` to keep Desktop's policy. On Windows, if people use WSL sessions, also set `disableWslSessions` to `false` in machine policy.
* Changed Claude Code's OpenTelemetry data to count every billed reply, including stopped and retried ones, so totals can rise without more use. Each try now has its own `api_request` event, so add them up for a request's total.
* Changed `blockReadsOutsideWorkingDirectories` where Claude uses Anthropic's API directly: in Auto mode, a shell command that may read outside the session's folders no longer asks, and Auto mode's safety check decides. Claude's file tools still refuse such reads.
* Changed `sshHostProgramsPreinstalled`: if an SSH host lacks the exact versions that Claude needs, Claude now uses older ones from the folder that you fill: Claude Code up to ten versions older, but not older than 2.1.347, and the SSH helper from the December 15, 2026 release or later.
* Improved the Plugins page for marketplaces whose `source` is `url`: it shows all plugins at once, downloads one only when it's added or installed by policy, and a faulty one no longer hides the others. If you set `manifestSha256`, update it whenever your list changes, or people can't add plugins.
* Fixed tool calls running without their inputs behind gateways that send a tool call's whole input at once. If you install Claude Code on SSH hosts yourself, they need 2.1.352 for this fix.
* Fixed every message failing on newer models behind a gateway that answers 403 to the beta value `per-turn-control-2026-07-01`, if the error names that value.
* Fixed `rm -rf .git` failing in the Code tab on a Mac, which could make the commands after it lose files.
* Fixed Claude undoing edits that you made by hand in a design or slide deck when it saved its older copy of the file.
* Fixed AWS IAM Identity Center sign-in for Amazon Bedrock: people were signed out when AWS briefly limited sign-in renewals, and signing in failed after you changed the sign-in region.
* Fixed Test connection in the Setup window, and the notice at launch, reporting HTTP 429 when the provider does answer Claude's own messages.
* Fixed tasks not running on Windows laptops with an 8-core Snapdragon X processor, because Claude's workspace froze or didn't start.

**v19.39161.0**

2026-12-17

Bundled Claude Code version: 2.1.351.

For administrators of SSH hosts: SSH helper version b1ed95ffed62b0c8bc4407649cafdd5df48a5df8. SSH host launcher contracts: 1 (sessions), 2 (plugin commands).

The notes of this release are under 19.39161.1.

**v19.28495.1**

2026-12-15

Bundled Claude Code version: 2.1.347.

For administrators of SSH hosts: SSH helper version 1934eedc486ef01a6a0c1b5c217f4216a95a0b88. SSH host launcher contracts: 1 (sessions), 2 (plugin commands).

These notes also cover 19.28495.0, which some computers got first, with the same Claude Code and SSH helper versions.

**General**

* (breaking) Changed sessions to refuse trusted root and intermediate certificates that aren't marked as a certificate authority, or are limited to another use. If your proxy or gateway depends on one, every message fails, though Test connection passes. Install a reissued one, then remove the old copy.
* Changed how sessions connect: they now try IPv6 and IPv4 addresses in turn (Happy Eyeballs, RFC 8305), usually IPv6 first. If you use an IP allowlist, add your IPv4 and IPv6 ranges.
* Changed local MCP servers: Claude Desktop no longer adds default values for optional arguments that Claude leaves out. Those could clear fields or archive records. Check that your servers apply their own defaults: one that only lists a dry run as its default now acts for real.
* Fixed Claude Setup on Windows deleting people's sessions and settings when it repaired a failed install. If it might, it now leaves Claude as it is and says what to do.
* Fixed Claude on Windows opening as a blank window when started as administrator on a computer that uses AppLocker, and sometimes freezing when started from a command line.
* Fixed most sent messages being lost when the app quit while Claude was still working in a task on your computer, while a new chat's file was uploading, or while you were offline. They now come back for you to send again.
* Fixed tasks failing until you restarted Claude, after temporary files had filled the workspace's disk or, on Linux, after Claude looked through very large folders.
* Fixed tasks losing a folder on a mapped network drive in Windows for good if the drive was unavailable when the app started or a message was sent.
* Fixed code that Claude runs in a task sometimes reading only part of a file in a connected folder on Windows.
* Fixed saving a skill file from a chat overwriting changes made to that skill after Claude prepared the file.
* Fixed exported records of tasks saying that a person allowed a tool when the app had allowed it by itself. In OpenTelemetry exports, counts of `user_temporary` fall, and those of `config` and `user_permanent` rise.
* Fixed a crash on Mac that could close the whole app when a dictation ended.

**Code**

* Changed what SSH hosts need: Claude Code 2.1.347 and the SSH helper version that begins with 1934eedc486e. If you install these on SSH hosts yourself, or serve them from your own mirror, add both before computers update. Until you do, updated computers might not start or reach SSH sessions there.
* Changed sandboxed commands: where Claude Code's own settings turn on the sandbox, they can no longer read saved SSH and cloud logins. To keep your current access, add each folder you need to `sandbox.filesystem.allowRead` in `~/.claude/settings.json` on the machine that runs the session.
* Changed saved logins: if a policy blocks a user's `allowRead`, an administrator can set `sandbox.credentials.preset` to `"none"` in Claude Code's managed settings. Only if it's your first managed setting, also set `parentSettingsBehavior` to `"merge"` to keep Desktop's policy. On Windows, if people use WSL sessions, also set `disableWslSessions` to `false` in machine policy.
* Fixed a conversation being deleted from claude.ai when Remote Control took over a minute to connect.
* Fixed archiving or deleting an SSH or WSL session also deleting the files of a disk or network folder mounted in its worktree, or unsaved files in another worktree inside it.
* Fixed Auto-fix pushing commits that you had made in the same folder and not pushed yet.
* Fixed SSH connections failing on the first launch after more than a week away, and some SSH sessions not resuming, with a message that the host doesn't have the conversation, although it did.
* Fixed the app freezing on Windows for up to a few seconds when you switch sessions or have the Code tab open.
* Fixed quitting Claude on Windows closing programs that Claude had opened, such as an editor with unsaved text or your browser.

**3P**

* Added `mcpFileUploadsEnabled` and `mcpFileDownloadsEnabled`, both off by default: Claude can send a session's files to the `http` servers in `managedMcpServers`, and save the files that those servers return, except in SSH and WSL sessions. Each key covers all those servers, so trust every one first.
* Added `browserFallback` to `inferenceIdpOidc` and `inferenceGatewayOidc`, for the `broker` sign-in flow. With `true`, sign-in continues in the browser when the operating system's account broker is missing or fails. First register the redirect URIs of both flows, and leave `resource` unset.
* Added Google sign-in for Claude Models on Google Cloud (Anthropic managed). Once all computers have this version, set `inferenceCredentialKind` to `interactive`, enter a desktop-app OAuth client in `inferenceVertexOAuthClientId` and `inferenceVertexOAuthClientSecret`, and list models in `inferenceModels`.
* Added Claude Platform on AWS and Claude Models on Google Cloud (Anthropic managed) as inference providers in the Admin Console.
* Added `allowedAdminConsoleOrgUUIDs` to Claude Code's managed settings: after sign-in, it applies the settings of the Admin Console organization that it names. In a new settings file, add `"parentSettingsBehavior": "merge"` to keep Desktop's policy.
* Added "Allow for this task" to approval cards for write tools of the built-in GitHub and Microsoft 365 connectors, in tasks and chats outside Auto. Tools that send messages or change events still ask every time. To have Claude always ask for another tool, set it to `ask` in `toolPolicy`.
* Changed Design and Slides from beta to generally available. They stay off until you turn on `artifactsEnabled`, with `artifactsDesignEnabled`, `artifactsSlidesEnabled`, or both.
* Changed SSH sessions in Code from beta to generally available. Defaults are unchanged: for installs that you manage, they stay off until you list hosts in `sshHostAllowlist`. Removing a host from the list now also ends the work running there, within minutes.
* Changed SSH sessions that start through your own launcher on the host to accept a Claude Code up to ten releases older than the one that Desktop asks for, but not older than 2.1.341. If you built the launcher from our sample, update it to use this.
* Changed deleting SSH sessions, on installs without the Admin Console: after the person confirms, the host's `WorktreeRemove` hook runs on the folders that its `WorktreeCreate` hook made. It can delete uncommitted work in them and the files of a disk mounted there, so check what your hook does before computers update.
* Changed `remoteFileDownloads`: `all` now also lets people save script files such as `.js`, `.ps1`, and `.bat` from SSH hosts and WSL. Programs and installers such as `.exe` are still refused.
* Changed Claude Code on Linux SSH hosts and in WSL to write once to its own process memory (`/proc/self/mem`) as it starts, on installs without the Admin Console. If your endpoint security reports that, allow it for Claude Code.
* Changed sessions to no longer start on a Claude Code older than 2.1.308 when the app can't download the current one. If your network blocks the download, allow `downloads.claude.ai`, or use the offline installer on macOS and Windows.
* Changed Claude Code to send a new beta value, `per-turn-control-2026-07-01`, with newer models. If messages fail because your gateway refuses it, set `toolSearchEnabled` to `false`. That turns off tool search, and now also leaves out this value.
* Changed Manual mode in the Claude tab, on a gateway or an Anthropic API key: your provider can now check shell commands, even with Auto mode off, and flagged ones don't run. Requests include details such as folder paths and a user name. Only if messages fail on a gateway, turn off `inferenceGatewayAutoModeServerChecks` and restart.
* Changed Claude in Chrome, where the claude.ai Admin Console manages Claude Desktop: tasks in Auto now use most sites without asking, and Auto's safety check judges what Claude does there.
* Changed Auto in the built-in browser: Claude opens most new sites without asking, and still asks about banks and high-risk sites.
* Changed new Code sessions in a folder on the computer: they can start while the person types. In a trusted folder, its hooks and MCP servers then run even if nothing is sent.
* Changed the built-in GitHub connector: Claude no longer asks before `merge_pull_request`, `push_files`, `create_or_update_file`, `delete_file`, `actions_run_trigger`, `pull_request_review_write`, or `delete_repository` if `toolPolicy` names it as `allow`. To keep the question, set `ask` before updating.
* Changed the built-in GitHub connector: where `toolsets` includes `all`, `code_security`, `dependabot`, or `secret_protection`, Claude can now dismiss, resolve, reopen, or assign security alerts. It asks first by default.
* Changed interactive pages from MCP servers: a page can load from websites that only its server's resource list names. In Code, it can send Claude a message each time you press Allow once, and use its own local server's tools that you switched off for Claude. Tools that your organization blocks stay blocked.
* Changed plugins in the Claude tab: one that its marketplace's `marketplace.json` no longer lists stops loading, as in Code. Plugins that you already took off a list stop at this update.
* Changed the Salesforce marketplace preset to Salesforce's generally available plugin. In an entry that you saved earlier, change `claude-prod` to `claude-prod-ga`.
* Changed offline installs with `disableAutoUpdates` on: if a packaged file can't be installed, Claude asks for a reinstall and no longer contacts Anthropic's download server.
* Changed `usageTags` (beta): with `chatsAndSessions`, people can tag chats and Code sessions outside projects, and with `header`, a tag also goes to your model provider as a request header. Tags now work in SSH and WSL sessions too.
* Changed scheduled tasks, on installs without the Admin Console, to ask your model provider to cache the conversation for five minutes instead of an hour, which costs less to write. A run that pauses for longer can cost more.
* Changed the Claude tab's workspace on macOS and Linux: from its next update, it can use less disk space. Keep some space free on Macs: if the disk fills up, files just written inside the workspace can be damaged, and commands fail until you restart the app.
* Changed the names of some settings in the app, the Setup window, and the Admin Console: they now speak of tasks, such as Allow tasks and Task retention period. Configuration keys keep their names.
* Removed Group by > Project from the Claude tab's sidebar, as of 19.9903.0. To see a project's tasks together there, pin the project.
* Fixed Code sessions in WSL being refused where `allowedWorkspaceFolders` is set and the computer's profile sets `disableWslSessions` to `false`. List folders as WSL names them, such as `~/code`, and install bubblewrap and socat there.
* Fixed some connectors giving Claude no tools when an organization runs six or more of them at one address that speaks only HTTP/1.1.
* Fixed one message that is too long for the model making every later message in the chat fail.
* Fixed some new sessions on Amazon Bedrock failing because they started on a model that AWS has retired, where `inferenceModels` isn't set. New sessions can now start on a different model, which can cost more or less. To choose it yourself, set `inferenceModels`.
* Fixed the built-in PowerPoint and Excel skills on Mac misreading a `µ` typed in the Symbol font, which could turn 250 µg into 250 mg.

**v19.9903.1**

2026-12-10

Bundled Claude Code version: 2.1.345.

For administrators of SSH hosts: SSH helper version b64ef881a84fdc08c3d2de36e2d39269e388a0bd. SSH host launcher contracts: 1 (sessions), 2 (plugin commands).

**General**

* Fixed plugins staying on an old version on Windows when one of their programs was running during an update.

**Code**

* Changed what SSH hosts need: Claude Code 2.1.345. If you install it on SSH hosts yourself, serve it from your own mirror, or start your own copy through a launcher, add it before computers update, or they might not reach SSH sessions there.
* Changed Stop in Code sessions to also end background agents' use of your apps, and added a Stop button that shows while they use them.
* Fixed older Code conversations being deleted on Macs because of `cleanupPeriodDays` under `Settings` in a `com.anthropic.claudecode` profile. Claude Code ignores it there again.
* Fixed the app freezing each time a session started on Windows, after one slow start.
* Fixed commands being refused in SSH and WSL worktree sessions opened on a subfolder, when the repository has a hook with a relative path.
* Fixed new worktrees starting from old commits in Bitbucket repositories that use SSH.

**v19.9903.0**

2026-12-10

Bundled Claude Code version: 2.1.341.

For administrators of SSH hosts: SSH helper version b64ef881a84fdc08c3d2de36e2d39269e388a0bd. SSH host launcher contracts: 1 (sessions), 2 (plugin commands).

**General**

* Changed Cowork to get Ubuntu package updates over HTTPS. If you let Cowork reach Ubuntu's servers through a firewall, allow HTTPS to `archive.ubuntu.com` and `security.ubuntu.com`, and on Arm computers `ports.ubuntu.com`.
* Reverted the Edit button on messages that wait for Claude's reply in a chat.
* Fixed "Wait for Claude" never closing the app when a Cowork task was waiting for your answer.
* Fixed a crash on Windows when the computer runs out of memory.
* Fixed a crash on Mac when macOS put in a text replacement late.
* Fixed Claude on Windows not updating where Windows can't download the update, such as when Delivery Optimization is off.
* Fixed the Windows installer failing, or leaving Claude unable to start, when run again on an Arm PC that has the x64 version.
* Fixed some cases where Claude did not fully close after you quit, which on macOS kept Claude from opening again.
* Fixed Cowork tasks failing to start or resume on computers that keep many thousands of tasks.
* Fixed Claude failing to open a Cowork task's own files on Windows when the task began before an update moved the app's data folder.
* Fixed MCP servers that you add to `claude_desktop_config.json` by hand being deleted at the next save when a comma is missing or extra.

**Code**

* Added Undo clear and Redo clear to Code sessions, to bring back messages from before a `/clear`, also after a restart.
* Changed Claude Code on macOS to apply settings under `Settings` in a `com.anthropic.claudecode` profile. A `cleanupPeriodDays` there permanently deletes older Code conversations, so remove it before computers update.
* Fixed Auto-archive deleting files saved in a session's worktree after its pull request was merged, and SSH and WSL sessions losing ignored files from their worktree when unarchived right after being archived.
* Fixed Code sessions and worktrees failing on Macs where an organization limits which apps can run.
* Fixed scheduled tasks asking about the same website in Chrome at every run after you chose to always allow it.
* Fixed a cause of the app freezing on Windows when a mapped network drive stops responding.

**3P**

* Added Claude Platform on AWS as an inference provider: set `inferenceProvider` to `anthropicAws`, with `inferenceAnthropicAwsRegion` and `inferenceAnthropicAwsWorkspaceId`.
* Added Claude Models on Google Cloud (Anthropic managed) as an inference provider: set `inferenceProvider` to `anthropicGoogleCloud`, with `inferenceAnthropicGoogleCloudProjectId` and `inferenceAnthropicGoogleCloudWorkspaceId`.
* Added `coworkVmDiskSizeGB`: the size of each user's disk for Cowork's working files, from 10 to 100 GB (10 if unset). An existing disk keeps its files and grows at the next start if the computer has 5 GB free.
* Added `iosSimulatorEnabled`, off by default: shows the iOS Simulator in Code on macOS 15 or later with Xcode. Claude's simulator tools run outside Code's sandbox.
* Added `mcpWriteToolsAlwaysAllowEnabled`: set it to `false` so people can't choose "Always allow" outside Code for connector tools that aren't marked read-only. Approvals that they saved for those tools stop applying there, except in scheduled tasks.
* Added `artifactsClaudeEnabled` and `artifactsConnectorsEnabled`: set the first to `false` to stop live artifacts from asking Claude, and the second to stop them from calling people's connectors.
* Added `artifactsDesignSystemsEnabled` (beta): set it to `false` so people can't add or pick a design system for Design and Slides.
* Added Code Mode (experimental) to installs that you manage, for people who turn it on in `settings.json`, if `coworkEgressAllowedHosts` is `*` and you don't limit folders or built-in tools. To keep it off, add `REPL` to `disabledBuiltinTools`.
* Added interactive pages from MCP servers to Code sessions. A page can load from the websites that it names, if `coworkEgressAllowedHosts` allows them.
* Added SharePoint lists and HTML pages to the built-in Microsoft 365 connector, where `scope` allows them. By default, Claude asks before it changes or publishes anything. To turn both off, set `sharepoint_get_lists` to `blocked` in `toolPolicy`.
* Added OneNote, sharing links, and contact details in people search to the built-in Microsoft 365 connector, where `scope` allows them. Add new permissions to `scope` only once every computer has this version.
* Changed `disabledBuiltinTools`: an entry for `WebSearch` or `WebFetch` can now cover only Code, or everything except Code. Keep at least one plain entry in the list, or older versions turn off every built-in tool.
* Changed `disabledBuiltinTools`: an entry `mcp__memory` now turns off Claude's memory outside Code. An entry that you already have, to block an MCP server named `memory`, does too.
* Changed `allowedPluginMarketplaces`: automatic entries on your own server, and for four of Anthropic's marketplaces, now install without a commit SHA and follow the newest version. To keep one off, set `installationPreference` to `available` before computers update.
* Changed plugins marked `required` in a `marketplace.json` on your gateway or configuration server: the app reinstalls them at each sync, and people can't remove them. To let people remove one, mark it `auto_install`.
* Changed plugin marketplaces that set `metadata.pluginRoot`: a plugin stored there loads only if its `source` starts with `./` and gives its full path from the marketplace's root. Correct other entries before computers update.
* Changed how `inferenceMaxTokensPerWindow` counts: it now includes all output of each model call while Claude is working, subagents' calls too. People reach the limit sooner in long tasks.
* Changed web search through your organization's own search provider to run without asking in Cowork and Chat. To keep the question, set `WebSearch` to `ask` in `builtinToolPolicy`.
* Changed `builtinBrowserBlockedDomains`: it now also applies when `builtinBrowserDefaultDomainPolicy` is `block`. If Claude can't open a site that you allow, remove it from the blocked list.
* Changed archiving in Code: after a session's pull request merges, archiving by Auto-archive or by Claude deletes its worktree's untracked files in more cases. To keep such files, commit them or move them out of the worktree.
* Removed the Cowork page from Settings. Its settings are now under Desktop app, and your Global instructions are in Your Claude.
* Removed the Quick task button, "Open as quick task," and its keyboard shortcut.
* Fixed the Setup window's firewall allowlist leaving out hosts that browser sign-in to claude.ai or Claude Console needs, such as `challenges.cloudflare.com`. If you use either sign-in, copy the list again.
* Fixed automatic SSH reconnects on Mac and Linux giving empty answers to a jump host that asks for a password or code, which could lock an account.
* Fixed a scheduled task that hadn't run yet losing its working folder a week after the session that created it was deleted, where `codeSessionRetentionDays` is set.
* Fixed archiving a Cowork project deleting its name, instructions, links, and folders.
* Fixed sign-in to the organization's configuration server showing "Sign-in did not complete" though it worked, and the Code window asking for sign-in with no button to press.
* Fixed macOS asking to install the command line developer tools each time Claude starts or syncs plugins, where `allowedPluginMarketplaces` lists a Git marketplace.
* Fixed Bedrock requests failing on networks that need a proxy when your AWS profile assumes a role.

**v18.57950.2**

2026-12-09

Bundled Claude Code version: 2.1.341.

For administrators of SSH hosts: SSH helper version b64ef881a84fdc08c3d2de36e2d39269e388a0bd. SSH host launcher contracts: 1 (sessions), 2 (plugin commands).

**Code**

* Changed what SSH hosts need: Claude Code 2.1.341. The SSH helper is unchanged. If you install Claude Code on SSH hosts yourself, or serve it from your own mirror, add this version before computers update. Otherwise, sessions there might not start.
* Changed Accept edits mode to ask before running `mv`, unless an allow rule such as `Bash(mv *)` approves it.
* Changed Bash commands on Windows to keep double backslashes as written. Check saved commands and skills that doubled them.

**3P**

* Changed sandboxed commands in the Code tab: where Claude Code's own settings turn on the sandbox, these commands can no longer read saved SSH and cloud logins. To keep access, set `sandbox.credentials.preset` to `"none"` and `parentSettingsBehavior` to `"merge"` in Claude Code's managed settings.

**v18.57950.1**

2026-12-08

Bundled Claude Code version: 2.1.337.

For administrators of SSH hosts: SSH helper version b64ef881a84fdc08c3d2de36e2d39269e388a0bd. SSH host launcher contracts: 1 (sessions), 2 (plugin commands).

These notes also cover 18.57950.0, which some computers got first, with the same Claude Code and SSH helper versions.

**General**

* Added a notification one minute before the app restarts itself to install an overdue update.
* Fixed apps crashing or losing saved data when Claude read their SQLite database in Cowork.
* Fixed Claude emptying an attached file in Cowork when it copied the file back into a connected folder.
* Fixed Claude sometimes overwriting an edit that you made to a file in your folder after Claude had read or saved the file.
* Fixed Claude Setup on Windows deleting Cowork tasks and settings when it replaced an installed Claude with the version that needs no administrator rights.
* Fixed many more cases of clicks and key presses being ignored just after a button, menu, dialog or approval card appeared, moved or changed.
* Fixed many cases of typed words or messages being lost, or Send being ignored, while a chat or Cowork task was loading or a file was still attaching.
* Fixed commands in Cowork failing for good once the workspace's disk was full. To free space, use Help > Troubleshooting > Free Up Cowork Disk Space, which can now also delete old sessions' working files.
* Fixed many cases of Claude on Windows opening signed out when you reopened it right after closing it.

**Code**

* Changed plugins in Code sessions: where your organization turns off local MCP servers, most plugins' local servers don't start, and the session says so. Before you update, change any hook that checks actions through such a server.
* Changed what SSH hosts need: Claude Code 2.1.337 and the SSH helper version that begins with b64ef881a84f. If you install these on SSH hosts yourself, or serve them from your own mirror, add both before computers update. Until you do, updated computers might not start or reach SSH sessions there.
* Changed Discard, when you switch branches, to move new files to the Trash instead of deleting them.
* Fixed Allow doing nothing on long permission requests until you had scrolled to the end.
* Fixed archiving or deleting a worktree session deleting a separate repository inside the worktree, and the automatic cleanup of unused worktrees deleting new files.
* Fixed deleting a session, or Discard, Stash and Commit as WIP, deleting the files of a disk, bucket or server folder mounted inside the session's or project's folder on macOS and Linux.
* Fixed Claude Code updates deleting other folders in the app's `claude-code` data folder, including conversations kept there.

**3P**

* Added `autoUpdaterIdleRestartHours`: how many hours a Claude window in front can hold back a downloaded update on an idle device. Claude shows a notification one minute before it restarts. If the key is unset, the hold lasts until the update force-installs.
* Added `liveArtifactsEnabled`. Set it to `false` to turn off live artifacts, the interactive pages that Claude saves on people's computers. Existing ones then show only as a saved picture. If the key is unset, live artifacts are on.
* Added `usageTags` (beta): tags, such as client, that people fill in on Cowork projects. Your telemetry collector receives each project's tags with its usage, so you can see what a project costs.
* Added `projectCoordinatorEnabled`, off by default. Set it to `true` to give Cowork projects a main chat: people ask for what they need, and Claude starts threads that work at the same time and reports back. With it off, main chats from 18.57950.0 can still be read, but take no new messages.
* Added Code Mode (experimental) to local Code sessions and Linux and Mac SSH hosts on Bedrock, Vertex AI or Foundry, for people who turn it on in `settings.json`. Installs configured by a device profile or a server don't get it. To keep it off elsewhere, add `REPL` to `disabledBuiltinTools`.
* Added support for `WorktreeCreate` hooks on Linux SSH hosts: with Worktree on, a new session works in the hook's folder. It's on for Bedrock, Vertex AI, Foundry and most gateways without the Admin Console, so check your hosts' hooks. To turn it off, add `EnterWorktree` to `disabledBuiltinTools`.
* (breaking) Changed Auto mode in Code where Anthropic has ended its built-in check: if `inferenceGatewayAutoModeServerChecks` is `false` or the provider's check can't pass your gateway, Code asks people to approve risky actions or refuses them. To avoid this, let it pass, then remove the `false`.
* Changed tool search to be on by default on most gateways: Claude loads connector tools only when it needs them. If your gateway refuses the new beta value with an error other than 400 or 422, requests fail. Set `toolSearchEnabled` to `false` to keep it off.
* Changed the import prompt to show by default where `claudeAiImport.enabled` is on and Claude finds earlier sessions on the device. To keep it off, set `claudeAiImport.bannerBehavior` to `off`.
* Changed `toolPolicy` in `managedMcpServers`: in Chat and Cowork, a tool set to `allow` by its exact name no longer asks at every call when a wildcard, such as `"*"`, is set to `ask`. In Code, Claude Code's usual approval still applies.
* Changed `toolPolicy` for the built-in Microsoft 365 connector: an `allow` naming a tool that sends mail, changes events or posts in Teams counts if set by device management or the Admin Console. Chat and Cowork on people's computers then don't ask, even if set earlier. To keep approval, use `ask`.
* Changed `allowedPluginMarketplaces`: a marketplace in a private repository that has a credential and installs automatically no longer needs a commit SHA, and follows the newest version. Such entries that you had already marked automatic start to install after the update.
* Changed automatic marketplaces in `allowedPluginMarketplaces` to also install plugins that they list from other repositories on github.com, gitlab.com, bitbucket.org or the marketplace's own host. For pinned and `url` marketplaces, this covers only plugins with a full commit SHA in `sha`.
* Changed the Setup window's firewall allowlist for the built-in Microsoft 365 connector to include `*.svc.ms` and your cloud's SharePoint domains, where file content comes from. Export the list again and add the new rows to your firewall or proxy.
* Changed scheduled Cowork tasks so that a permission request with no answer is declined after two hours. Claude then finishes the task without that step and without later steps that need your approval. Before, the task waited until you answered.
* Changed the default model with a Claude API key or Console sign-in to match Claude Code in the terminal, instead of the newest model. A model you picked and an administrator's model list are unchanged.
* Changed Customize to one Plugins page that lists plugins, connectors and skills together.
* Deprecated `coworkTabEnabled`, `chatTabEnabled` and `chatAdvancedFileAnalysisEnabled`: the app stops reading them at 12:00 PM PT on December 17, 2026. Where they keep both Chat and Cowork off, both turn on then, or when you remove the settings, unless `desktopHome` is `off`.
* Fixed the exported Group Policy template starting each session retention period at 1 day, which deleted people's idle sessions when an administrator enabled the policy without changing the number. Policies that you have already set keep their number, so check them.
* Fixed the app on Windows opening claude.ai instead of your provider when PowerShell had written the saved configuration file.
* Fixed Cowork's workspace failing to start when the app can't download the workspace's copy of Claude Code. Shell commands and file previews work, and plugin commands fail until a download succeeds.
* Fixed chats in a project failing to save to memory when `allowedWorkspaceFolders` covers the whole home folder. Claude can now save notes in these chats, unless Claude Code's `allowManagedPermissionRulesOnly` is on.
* Fixed the built-in GitHub connector asking people to sign in again every eight hours when the organization's GitHub app issues tokens that expire. People who are signed in now sign in once more after the update.
* Fixed skill folders that were renamed, copied or added by hand being deleted at the next sync. They now go to the Trash.

**v18.35363.2**

2026-12-04

Bundled Claude Code version: 2.1.335.

For administrators of SSH hosts: SSH helper version 3754268ff2b79cd48061380c856bf0e0153061f7. SSH host launcher contracts: 1 (sessions), 2 (plugin commands).

These notes also cover 18.35363.0, which many computers got first, with the same Claude Code and SSH helper versions.

**General**

* Changed the x64 version of Claude on Windows on Arm computers: from 18.35363.0 on, it moves to the Arm version at its next update.
* Changed downloads and automatic saves that skip the save dialog: characters such as ampersands, quotes and emoji in file names are replaced with underscores.
* Changed plugins to load no connectors from a file, such as `.mcp.json`, that starts with a byte-order mark, except plugins that your organization provisions in third-party deployments. The plugin's page names the file and says how to fix it.
* Fixed many cases of clicks and key presses being ignored for a moment just after a button, card or menu appeared or moved, including Allow and other approval buttons.
* Fixed a crash on macOS that could close the whole app when starting dictation.
* Fixed a typed message being lost when the message box had to restart.
* Fixed some cases of losing a file on a network drive: when Cowork's shell commands on Windows saved over it, or when a download replaced it as the connection dropped.
* Fixed some cases of a Cowork task going missing from the sidebar after the app stopped while saving it.
* Fixed scheduled Cowork tasks that you start with Run now refusing some actions instead of asking.

**Code**

* Added a setting, Sessions with no folder, that lets your phone or claude.ai start a Remote Control session on your computer without choosing a folder. The setting is off by default, and it isn't available in third-party deployments or where a HIPAA restriction applies.
* Added a list of saved SSH connections to the `settings.json` page in Settings, so you can view a host's Claude Code settings. This feature isn't available in third-party deployments, where `allowedWorkspaceFolders` is set, or where a HIPAA restriction applies.
* Changed what SSH hosts need: Claude Code 2.1.335 and a new SSH helper version (shown above). If you install these on your SSH hosts yourself, or serve them from your own mirror, add both before computers update. Until you do, updated computers might not start or reach SSH sessions there.
* Fixed some cases of losing work in a worktree when you archived or deleted its session, removed the worktree, or at the automatic cleanup.
* Fixed Discard, or starting a session on another branch, deleting work in a separate repository or submodule inside the folder.
* Fixed some sessions failing to start: when skill syncing never finished, in a folder that was only briefly unreachable, and with a new worktree when a project file couldn't be read for a moment.
* Fixed a rare case of saving an SSH connection removing the connections kept in `settings.json`.
* Fixed test runs, builds and linters that failed behind a pipe, such as `npm test | tail`, showing as passed in the transcript.
* Fixed new sessions with a `WorktreeCreate` hook failing with "This workspace isn't trusted" instead of asking you to trust the folder, when only a parent folder was trusted.
* Fixed some cases of a task on an SSH host stopping when the connection dropped or was cut while reconnecting.

**3P**

* Added organization plugins on Linux. Claude Desktop installs the plugins that administrators place in `/etc/claude-desktop/org-plugins`. Organization plugins with read-only folders now install on macOS and Linux too.
* Added the spend limit to Settings > Usage for people who sign in to a Claude apps gateway that reports one. Settings > Usage also has a "This month" range and, where cost estimates are on, a total.
* Added a Keyboard shortcuts page in Settings, where the Code tab is on. You can change or turn off shortcuts and make Enter start a new line in Code. Cmd+/ on macOS, or Ctrl+/ on Windows and Linux, opens that page, and default shortcuts follow the keyboard layout.
* Changed `managedMcpServers`: an entry's `headers` and `headersHelper` output go only to the scheme, host and port of its `url`. If a sign-in address elsewhere needs those headers, serve that address at the same scheme, host and port, or exempt it at your gateway, before computers update.
* Changed skill scanning to accept just under 1 MB of text, in one file or several, when your model list has Claude Opus 5.5 or Claude Sonnet 5.5, unless its entry sets `supports1m` to `false`. A model under another name needs `behavesAs`.
* Changed Settings to the layout used on claude.ai, with pages regrouped and some renamed, such as System to Desktop app. To browse plugins, open Customize > Plugins > Discover instead of the Directory dialog.
* Changed the message box in Chat and Cowork: in an open chat or task, the model picker is now in a row under the box. In a Cowork task, the folder and permission pickers are in that row too.
* Changed the keyboard shortcuts on most approval cards in Cowork: Ctrl+Enter (Cmd+Enter on macOS) allows once and Esc declines. Enter by itself and the number keys are no longer shortcuts there.
* Changed Cowork where `builtinBrowserEnabled` is on: in a task you attend, Claude no longer asks at each step on a private site that you added to Allowed sites in Settings. To keep the prompts, set `mcpPersistentAlwaysAllowEnabled` to `false`, which also ends saved approvals in Chat and Cowork.
* Changed connector calls: after a connector renames its tools, your next message usually picks up the new names.
* Changed the version check for an SSH host's `processWrapper` launcher: it can now start a later Claude Code release (within 30 patches) if it passes the environment and every argument on.
* Fixed Claude Desktop freezing repeatedly after launch when `managedMcpServers` lists many tools in `toolPolicy`.
* Fixed some cases of local sessions restarting, or telemetry going to your collector with an expired token, after the sign-in token renews, where `otlpAuthMode` is `inference-credential`.
* Fixed Teams message search in the built-in Microsoft 365 connector failing with "Unexpected resource type" for some organizations on GCC High.
* Fixed plugin marketplaces in a git repository failing to download or update on Windows with some versions of Git for Windows, such as 2.56.0.
* Fixed conversations imported from Claude.ai opening as read-only Cowork tasks when Chat is on and Cowork is off. Those that nobody continued or archived now open as chats.
* Fixed shell commands in a Cowork task or chat continuing to fail after the workspace stopped unexpectedly. They work again from your next message.
* Fixed some cases of Claude saying that no connector is set up when your organization's connector is only switched off or signed out. It now usually names the connector and points to Connectors in the + menu.

**Coming soon: Code Mode in the Code tab**

2026-12-02

The experimental [Code Mode](https://code.claude.com/docs/en/code-mode) is coming to the Code tab. It stays off for anyone who doesn't turn it on. To keep it off for your organization, deploy the setting that fits (both, if you have both) before your computers update:

* If people sign in with a Claude account, set `CLAUDE_CODE_EXPERIMENTAL_CODE_MODE` to `0` in the [Claude Code managed settings](https://code.claude.com/docs/en/code-mode#block-code-mode-for-your-organization) that you already have. This also turns Code Mode off in the terminal. To cover people who use an account outside your organization or set up their own provider, use an MDM policy or a managed settings file. If you create new managed settings, also set `parentSettingsBehavior` to `"merge"` there, to keep Desktop's policy. On Windows, a new managed settings file stops [WSL sessions](https://code.claude.com/docs/en/admin-setup#wsl-sessions-in-claude-code-desktop) until you allow them.
* If you deploy Claude Desktop with a third-party provider, add `REPL` to [`disabledBuiltinTools`](https://claude.com/docs/third-party/claude-desktop/configuration#disabledbuiltintools).

**v18.19841.1**

2026-12-01

Bundled Claude Code version: 2.1.334.

For administrators of SSH hosts: SSH helper version edb2ad3a106edb03d3c0ac4bde42f95ac690d975. SSH host launcher contracts: 1 (sessions), 2 (plugin commands).

**General**

* Changed how Claude Desktop versions are numbered: the first number moves to 18. These notes also cover 18.19841.0, which some computers got first, with Claude Code 2.1.332. If you update from 6.28899.6 or earlier, read the notes for 7.37095.0 too, because those changes also arrive.
* Added installing an artifact as an app with its own window and icon (beta) on macOS and Windows. On Enterprise plans, an owner must turn it on first. IT admins can turn it off on a computer with settings in the policy templates. This feature isn't available in third-party deployments.
* Added a warning on Windows when machine policy in `HKLM` keeps per-user policy in `HKCU` from applying. The log and the diagnostic report name the settings that aren't applied. To apply one of those settings, set it in `HKLM`, then restart Claude.
* Changed MDM profiles with only app-behavior keys, such as `disableWslSessions`: they override user values, and server values in third-party deployments, only for the keys they set and keys that could undo them. Other values, such as an old proxy, now apply. To enforce an app-behavior key, add it.
* Changed local MCP servers that the app starts, including an administrator's, and most desktop extensions to start in a fixed folder: home on Linux, `/` on macOS, and on Windows `System32` for MSIX installs or else Claude's program folder. Use full paths for files that a server's configuration names.
* Changed marketplace plugins that have no `plugin.json` of their own: a command that the marketplace's entry defines by name can be missing. To keep such a command, ship it as a file in the plugin's `commands` folder.
* Changed approval cards: a shortcut such as Cmd+Enter on macOS, or Ctrl+Enter on Windows and Linux, usually no longer needs a second press. Number keys answer a tool's approval card only while the card has keyboard focus. From an empty message box, that shortcut allows and Esc denies.
* Improved screen reader support. VoiceOver commands no longer open Quick Entry. Quick Entry's controls on macOS and its window on Windows and Linux now have names. The "Couldn't connect to Claude" and crash screens take focus. Tab returns to Claude after a screen reader reaches a blank area.
* Fixed many cases of approval buttons and cards ignoring a click until you clicked again. On some Macs, Allow and Upload in folder, local network and artifact prompts did not respond at all.
* Fixed one cause of losing an existing file when a download that replaced it failed to save on a network or virtual drive. Saving to some of these drives fails, sometimes without a message, or can still lose the file being replaced, so choose a local folder on the computer that runs Claude instead.
* Fixed a file being lost when you chose to replace it with two downloads that finished at the same time. The second download now saves under the next free name, such as `report_1.pdf`.
* Fixed Claude freezing on macOS when VoiceOver or Full Keyboard Access was turned on while computer use was enabled.
* Fixed some causes of Claude and the taskbar freezing on Windows while Claude was starting. Windows again hides the tray icon after each update. This change doesn't apply to third-party deployments.

**Code**

* Added editing Claude Code's `settings.json` on this computer in Settings, under Claude Code. This feature isn't available in third-party deployments, where `allowedWorkspaceFolders` is set, or where a HIPAA restriction applies.
* Changed the Claude Code version that SSH hosts need to 2.1.334. If you install Claude Code on your SSH hosts yourself, or serve it from your own mirror, add 2.1.334 before computers update. Until you do, updated computers might not start or reach SSH sessions on those hosts.
* Changed the OpenTelemetry `service.name` from `claude-code` to `claude-code-desktop` when no service name is set, as is often the case on SSH hosts and in WSL. Update dashboards, alerts and filters that match `claude-code` to also match `claude-code-desktop`.
* Changed `allowedWorkspaceFolders`: where Claude Code managed settings apply, on the computer or on a Linux or macOS SSH host, the app refuses changes by Claude's file tools to a folder whose `mode` is `ro`. To let Claude edit such a folder, set its `mode` to `rw`.
* Changed SSH sessions behind an organization's launcher that stays running: once Claude Code runs, the launcher's exit code 137 counts as a kill of Claude Code, and the app usually restarts Claude Code and continues the turn. The launcher shouldn't exit with 137 for any other reason.
* Changed new local sessions whose worktree's folder can't be set up: a session that you start usually starts in the project folder instead of stopping, and a notice says so. Claude then edits your files directly, on the folder's current branch. You can change the Worktree location in Settings.
* Changed deleting a local session: you may not be able to resume its conversation in a terminal afterwards, including a conversation that you continued there or opened in the app by resuming or importing it. Delete can now also offer to delete the session's closed side chats.
* Changed `allowedWorkspaceFolders` on SSH hosts: if a listed folder is a symbolic link and stops working, check where the link leads and list the project folders there.
* Changed split view: Claude in a local session can now open your other Code sessions beside it, not only the ones it started. In Manual, Accept edits and Plan modes it asks you first. Opening a session can start it and continue its work, as when you open it yourself.
* Changed the SSH connection dialog to show Password saved and Forget whenever a password is saved for the connection, including a password kept after your organization turned saved SSH passwords off. Select Forget to delete it.
* Fixed picking a branch for a new local session without a worktree losing commits, edits or an ignored file such as `.env`. The app now stops and says why. This fix doesn't apply to third-party deployments.
* Fixed some cases of lost messages in local sessions: earlier messages when a conversation file was locked or not readable, a message when Claude Code failed to start, and queued messages held after an error when you rewound or edited a message. The app now keeps these messages.
* Fixed unsaved file edits being lost, or saved outside the session's branch, when you closed a session's own window, or archived or deleted a session while the edits were in another window, in one of several selected sessions, or behind a minimized window. The app asks first or keeps the session.
* Fixed some cases of a worktree being removed with work in it: by automatic cleanup, when you archived or deleted its session, when another session was using it or had entered it, and, on macOS, when a new session started. The app now leaves such a worktree on disk.
* Fixed SSH faults: some first messages to a host that was still connecting being refused, doing nothing or starting in Manual, sessions ending on a slow link while large messages were sent, some commands being stopped after a reconnect, and some `ProxyCommand` connections failing on Windows.
* Fixed Rewind in a new fork of a local, SSH or WSL session overwriting or deleting files that the original session had changed. Rewind in a new fork now restores only files that Claude edited in that fork.
* Fixed causes of lost or damaged files: a Files pane save emptying the file on a full disk, removing a plugin marketplace deleting your own folder of that name, which the app now usually moves aside, and `~/.claude.json` with a syntax error being reset when you typed in a session with no folder.
* Fixed some cases of a local, SSH or WSL session losing its Needs input status before you answered, when a loop, CI or another session started a turn.

**Cowork**

* Added keyboard access to live artifacts and, in third-party deployments, designs and slide decks: Tab to the artifact, press Enter to go in, and press F6 or Esc to come back.
* Changed what happens when Cowork's workspace stops unexpectedly. Claude's next command no longer starts the workspace again, and commands fail until it starts. To start it, send a message in a new task.
* Changed the tools in Cowork's workspace. Scripts that import `uno`, `unoserver` or `pyoo` now need `libreoffice-python` instead of `python3`. Word 2003 XML files can show as XML or fail to convert. The Netpbm tools, such as `pnmtopng`, are removed.
* Changed some HTML, SVG and React files in tasks on your computer to show as code until you choose Show preview.
* Fixed a cause of files that Claude had just written inside Cowork's workspace on Windows coming back empty after a quit, an update or a restart of the workspace. Quitting can take a few seconds longer while the files are saved.
* Fixed one cause of Claude overwriting a file that another program had just created in a connected folder.
* Fixed, on Windows, most cases of Claude's shell commands saving a shortened copy of a file that another program just changed, or seeing a just moved or deleted folder as empty, and new files that Claude creates by appending reading as blank in a Documents folder that Windows keeps available offline.
* Fixed one cause of a file being deleted when Claude's shell commands changed only the letter case of its name in a redirected Documents folder on Windows. The command now reports success, but the name keeps its old letter case.
* Fixed Claude failing to save over a file whose name starts with an underscore on some mapped network drives on Windows.
* Fixed NumPy in Cowork's workspace sometimes returning wrong results when code used it from several threads at once, or crashing on a very large matrix calculation. Large matrix multiplications can now take longer.
* Fixed plugins failing to install or update when a marketplace keeps them in a separate public GitHub repository. In third-party deployments, `coworkEgressAllowedHosts` must allow `github.com`.

**3P**

* Added `codeSessionRetentionIncludeSshAndWsl` (default off): deletes idle SSH and WSL sessions from the computer, with no undo, 7 days past the `codeSessionRetentionDays` period, or usually 37 days if work waits or may still run. It can end Claude Code on SSH hosts.
* Added `replacesBuiltinTools` to `managedMcpServers` entries, so web fetch can get every page through an organization's own MCP tool. Set it on one server only, or web fetch turns off.
* Added `sshHostProgramsPreinstalled` (beta): the app runs the programs that it would install on a Linux SSH host only from a root-owned folder that you fill. Set it by device management. Fill hosts for each release before devices update, or they can't connect.
* Added an Accessibility group in Settings. Popups can stay on screen until you close them, and turning off Dynamic conversations keeps every message of a long chat on the page.
* Added details of recent app crashes and errors to the diagnostic report. Devices that block essential telemetry now log app crashes and some errors on the device, don't send them, and keep crash dumps, which can hold conversation text, on disk until they are logged.
* (breaking) Changed crash and error reports to go to claude.ai instead of Sentry. Blocking the Sentry hosts no longer stops them. To stop them, set `disableEssentialTelemetry` to `true`. To keep them, allow `claude.ai`. You can remove the Sentry hosts once every device has updated.
* Changed auto-compact in the Code tab: on a model with a 1M-token context window, Claude Code now compacts a long session near 400K tokens and shows a notice that says so. To keep 1M for that model, type `/autocompact 1m`.
* Changed `sonnet` to mean Sonnet 5.5 instead of Sonnet 4.5 with Vertex AI and Foundry, unless an `inferenceModels` entry has `anthropicFamilyTier` set to `sonnet`. That entry should name a current Sonnet that your account serves. With Bedrock, `sonnet` still means Sonnet 4.5.
* Changed `opus` to mean Opus 5.5 instead of Opus 4.6 with Foundry, unless an `inferenceModels` entry has `anthropicFamilyTier` set to `opus`. New Foundry sessions with no `inferenceModels` start on Sonnet 5.5. If an older Code conversation says the model isn't available, type `/model default`.
* Changed Amazon Bedrock with an API key or credential helper and no `inferenceModels`: new sessions with no saved model start on a geographic profile, such as `eu.`, where AWS lists one. AWS charges more for it, under a separate quota. To keep `global.`, list `global.` IDs in `inferenceModels`.
* Changed git entries in `allowedPluginMarketplaces`: the app copies files behind symbolic links, and the update fetches these marketplaces again, even at a pinned commit. A plugin whose folder or manifest is a submodule or a link it can't copy is left out. Use real files there, then update the pin.
* Changed Cowork and Chat where `allowedWorkspaceFolders` lists the home folder or a folder above it: `~/.claude/CLAUDE.md` and `~/.claude/rules` don't load. Put instructions for all Cowork tasks in Global instructions in Settings.
* Changed open chats, tasks and local Code sessions: after a change to Desktop's configuration, Claude Code's managed settings or `managed-mcp.json`, the next message usually restarts Claude Code and continues. A plugin change does too, for Code only on macOS. A task's background work can end.
* Changed connector calls: the app refuses a call to a tool that the connector's server didn't list when it last connected. If a reconnect brings renamed tools, start a new session. If it brings fewer tools, quit and reopen Claude once the server or gateway lists them all again.
* Changed session retention to keep a Code session past its retention period when its conversation history can't be cleaned up, and to try again about a day later, or sooner if the app restarts.
* Changed Cowork tasks where `otlpContentCapture` lists `assistantResponses`, `userPrompts` or `toolDetails`: Claude can now send you messages during a task. A collector that captures Claude's responses gets each message as a response. `toolDetails` alone records only the message's length.
* Changed `claudeAiImport.exportEnabled`: an export now also holds designs and slide decks (beta). Import brings them, without comments or script-saved data, if the new computer allows them and the user chooses "Import as my own". Removing that import deletes them, with any changes made since.
* Changed Cowork's workspace on Windows to take memory as it needs it, so it can start on computers that are low on memory. If memory runs out later, a command can fail after a long wait or the workspace can stop, usually with no message about memory.
* Removed the Beta label from `skillScanningEnabled`. Skill scanning is generally available, and it stays off until an administrator turns it on.
* Improved sign-ins that can't renew themselves. The notice at the bottom of the window stays until you sign in. A turn on an SSH host or in WSL can wait up to four minutes for an identity provider sign-in, and work left running on SSH hosts reconnects after you sign in at launch.
* Improved prompt caching in Cowork with Bedrock, Vertex AI, Foundry and gateways. The instructions that every task shares are now cached apart from each task's own instructions, so a new task can reuse them.
* Fixed remote MCP faults: a connector with no `oauth` setting not using its stored sign-in, Connect not starting a new sign-in after a refused token, Disconnect missing where a sign-in is needed again, and tool calls failing when the structured result is a list or a single value.
* Fixed AWS sign-in with an AWS profile failing on networks that inspect TLS traffic. The sign-in now trusts the certificates installed on the computer, unless you name your own certificate file, such as with `ca_bundle` in the AWS profile. Restart Claude after installing a certificate.
* Fixed Claude in Chrome reporting that it isn't connected on macOS 27 with the Enterprise Admin Console. Where Claude in Chrome is on and the app finds the extension in Chrome or Edge, the app adds its native messaging host file for that browser, unless IT installed one for all users.
* Fixed conversations failing at every message after a gateway or provider rewrote an API error about Claude's earlier thinking. On a 400 or 422 error with no known cause, the app now sends the request again, then again without that thinking, so a refused message can reach the gateway three times.
* Fixed Test connection in the Setup window not testing Vertex AI, and timing out on some first Amazon Bedrock setups. With a Vertex AI credentials file or Application Default Credentials, the test now sends one request to a model in your list, which Google Cloud bills.

**v7.37095.0**

2026-11-24

Bundled Claude Code version: 2.1.331.

For administrators of SSH hosts: SSH helper version edb2ad3a106edb03d3c0ac4bde42f95ac690d975. SSH host launcher contracts: 1 (sessions), 2 (plugin commands).

**General**

* Changed how plugin hooks run on macOS in Cowork and Chat, and in the Code tab of third-party deployments. Some hooks can now block actions that they didn't block before. Test your plugins' hooks on one Mac with this version before other computers update.
* Changed Python desktop extensions to keep packages and downloaded Python in Claude's data folder, so the app downloads these files again after this update. A computer that can't reach a package index or Python downloads can fail to install, reinstall or start such an extension until it reaches them.
* Removed picture-in-picture for videos in pages shown in the app, including the built-in browser.
* Fixed Cowork failing to start on Windows when FSLogix profile rules exclude the app's download folders.
* Fixed updates asking standard users for an administrator password on Macs where Claude was installed from the PKG of version 5.1231.0 or later. In third-party deployments, this needs the PKG of this release or a later one.
* Fixed tool calls to local MCP servers set up in the app failing with "Request timed out" after 60 seconds in Code, in Cowork and, in third-party deployments, in Chat. In Cowork and Chat, a call can now run for up to 3 minutes by default.
* Fixed unsaved work, such as an edit in the Files pane, being lost without a warning when quitting while Claude works, relaunching to update, or reloading the window.
* Fixed an open incognito chat being lost when Claude restarted by itself to install an update. The update now waits, for up to 72 hours by default, and Claude asks before it quits.
* Fixed an imported session losing its files for good when the app quit while copying them from another Claude install or profile on this computer. The next import now copies that session again with its files. An automatic import does this at the next launch.
* Fixed the Mac app freezing when a network share that holds an open project folder stopped responding, or crashing when that share disconnected. Also fixed a freeze of several minutes when a share disconnected while the Code tab was listing a folder on it.
* Fixed Chat and Cowork showing a generic error on Windows when security software blocks Claude Code.
* Fixed having to sign in again on Windows after restarting to update soon after signing in.
* Fixed typing in another app going nowhere on Windows after Claude updated itself while minimized.
* Fixed the app showing no message when an update that you started from a button in the app failed to download.
* Fixed files with the same name, dragged in together on macOS, all attaching with one file's content.
* Fixed Claude quitting on macOS when you pressed Cmd+Z in Quick Entry after pressing Esc or sending a message.

**Code**

* Added a warning before deleting a session that has no folder, naming the files that would be lost with it.
* Changed the Claude Code version that SSH hosts need to 2.1.331. If you install Claude Code on your SSH hosts yourself, or serve it from your own mirror, add 2.1.331 before computers update. Until you do, updated computers might not start or reach SSH sessions on those hosts.
* Changed the SSH helper version that SSH hosts need (shown above). If you install the helper on your SSH hosts yourself, or serve it from your own mirror, add the new version before computers update. Until you do, updated computers might not start or reach SSH sessions on those hosts.
* Changed `disableRemotePreviewScripts` and `disableBrowserExternalNavigation` in Claude Code's managed settings to also cover the Files pane, which shows SSH and WSL `.html` files as code where either is `true`. In a new settings file, add `"parentSettingsBehavior": "merge"` to keep Desktop's policy.
* Changed Code sessions where `syncClaudeAiSkills` or `syncClaudeAiPlugins` is `false` in Claude Code's managed settings. They usually start without the skills or plugins that key syncs, including required plugins and their hooks. Third-party deployments don't get this content.
* Changed local Code sessions to save no file snapshots where `fileCheckpointingEnabled` is `false` in Claude Code's managed settings. Rewind then restores only the conversation.
* Fixed a session reopening empty or on the earlier conversation, or a new fork going missing, when the app crashed or was force-quit right after a first message, a message sent after `/clear` or a rewind, Undo rewind, or a fork.
* Fixed some cases of Rewind undoing another chat's edits in the same folder: a side chat now rewinds only its conversation, and the main session restores no files while a side chat is working. A second rewind or message edit in a row now says that it leaves your files as they are.
* Fixed Stash and Discard in the "Uncommitted changes" dialog deleting ignored files that had taken the place of a committed file or folder, and Stash undoing edits to files marked assume-unchanged without saving those edits. The dialog now stops and names the files.
* Fixed open files becoming read-only, and unsaved edits unsavable, after choosing a folder for a session that started without one.
* Fixed local worktree sessions started from another branch comparing with, and opening their pull requests against, the default branch. The fix needs that branch to be on GitHub and a signed-in `gh`.
* Fixed some SSH connections failing with "Claude Code won't start" where Claude Code on the host is slow to start the first time, and the SSH sign-in dialog closing before the sign-in had been tried.
* Fixed some SSH sessions in the Mac and Linux apps stopping to wait for you after a short network drop while you were away, on hosts that allow one session per connection and ask you to sign in yourself.
* Fixed an idle Terminal tab ending the whole SSH session on some Linux hosts that log out idle terminals. The fix applies in the Mac and Linux apps when the app can sign in again directly and without a prompt, so not through a jump host or `ProxyCommand`.
* Fixed clicks in the iOS Simulator pane doing nothing when the mouse was still moving as you let go, and Claude's first tap being lost or delayed after Claude launched an app on a simulator whose pane was not open yet.

**Cowork**

* Changed shell commands to refuse new hard links in connected folders. `ln`, `cp -l` and `git clone --local` fail in those folders. `cp -a`, `rsync -H`, `tar x` and a `mv` into one of those folders report an error and bring only one name of each hard-linked file. Copy a file instead of linking it.
* Fixed a file on a mapped network drive or an exFAT or FAT32 disk being deleted on Windows when Claude saved over it while another program or task had it open.
* Fixed automatic cleanup that could delete working files of another account's tasks on the same computer when Cowork's workspace disk ran low. Also fixed Free up space and retention periods leaving part of a task's files behind when deleting the task. Files left by earlier deletes stay.
* Fixed an issue that could leave the task list empty after launch or an account switch, or make deleting a task fail.
* Fixed earlier messages disappearing from long tasks on your computer after you edit a message or restart from one. This fix doesn't apply to third-party deployments.
* Fixed a task's commands failing after Cowork's workspace stopped unexpectedly, such as after the app was force quit on Windows. The next command now usually starts the workspace again.
* Fixed parts of a command's output going missing on Windows and Linux while the app was busy.
* Fixed the workspace being deleted and downloaded again when Claude's data folder is reached through a junction, symbolic link or disk mounted in a folder. The workspace still can't start on such a computer, so the error now names the folder that must be a regular folder.
* Fixed "Reinstall workspace" ending running tasks without asking. The app now offers to wait for Claude, as it does when you quit.
* Fixed the file preview in tasks on your computer showing "Not found" for a PDF, HTML or SVG file after you attached the file to the task. On Windows, the preview now also opens these file types from a mapped network drive.

**3P**

* Added Design and Slides (beta): people can make designs and slide decks with Claude and edit them in the app. Both are off by default. To turn them on, set `artifactsEnabled` and also `artifactsDesignEnabled`, `artifactsSlidesEnabled` or both.
* Added design systems (beta) for Design and Slides: Claude uses your brand's colors, type and logos. People add their own design systems in Settings. To offer design system plugins to everyone, list the plugins in `artifactsDesignSystemPlugins`.
* Added Code sessions over SSH to Linux and macOS hosts where you use Bedrock with a named AWS profile. Claude Code signs in with the host's own profile of that name, and this computer's AWS credentials are not sent. `sshHostAllowlist` limits which hosts people can open.
* Added Code sessions with no folder: the app makes a private folder. When a person deletes the session, the app deletes that folder and its files, usually a week or more later, even if `codeSessionRetentionDays` is shorter. When that setting deletes the session, the app usually deletes them at once.
* Added `CLAUDE_CODE_DISABLE_SHIP`, which the app sets to keep Claude Code 2.1.331's new `/ship` and `/steward` commands off. If your own launcher starts Claude Code and clears or filters the environment, make the launcher export `CLAUDE_CODE_DISABLE_SHIP=1` after it clears or filters.
* Added connectors, your own MCP servers and some of the app's own tools to Code sessions in WSL. The connectors, servers and tools run on Windows, not in the WSL distribution, under the same MCP settings and tool policy as in a local session.
* Added messages from Claude in the middle of a Cowork task, on supported models. Claude doesn't send these messages where `otlpContentCapture` includes `userPrompts`, `assistantResponses` or `toolDetails`.
* Added a one-line file with each release's bundled Claude Code version, from 6.28899.2 on, so that administrators of SSH hosts can read it from a script: `https://downloads.claude.ai/releases/win32/x64/<desktop-version>/claude_code_version`. Every platform's file says the same.
* Changed local Code sessions to update plugins automatically from marketplaces that have auto-update on in Claude Code. Updated hooks and MCP servers run from the next session without asking. A withdrawn plugin can be removed with its saved data. `allowedPluginMarketplaces` entries aren't affected.
* Changed local Code sessions to request Anthropic's plugin list from `api.anthropic.com` within ten minutes of starting. To stop that request and automatic plugin updates, set `disableAutoUpdates` or `disableNonessentialTelemetry` to `true`, or `userPluginMarketplacesEnabled` to `false`.
* Changed how Claude Code on Windows, outside WSL, reads `HKLM\SOFTWARE\Policies\ClaudeCode`. Like `managed-settings.json`, it can replace some Desktop managed settings; `"parentSettingsBehavior": "merge"` in each one you have usually prevents that. Claude Code won't start on invalid JSON in that key.
* Changed SSH sessions from Mac and Linux computers on Bedrock, Vertex AI, Foundry or a gateway: most plugins' hooks now run on Mac and Linux hosts as the SSH user, but aren't guaranteed to run. This doesn't apply with the Enterprise Admin Console or a Claude apps gateway that serves `code:` settings.
* Changed SSH plugin hooks: to stop them on an SSH host, set `allowManagedHooksOnly` to `true` in Claude Code's managed settings on that host. In a new settings file, add `"parentSettingsBehavior": "merge"` to keep Desktop's policy.
* Changed SSH plugin hooks: `allowManagedHooksOnly` set to `true` in Claude Code's managed settings on a person's computer keeps plugins' `hooks` folders off SSH hosts and stops those hooks on the computer. In a new settings file, add `"parentSettingsBehavior": "merge"` to keep Desktop's policy.
* Changed where Claude keeps the data of a new Claude profile on Windows 10 (21H2 and later) and Windows Server 2022, except in the Microsoft Store version: in `%LOCALAPPDATA%\Claude-3p`, outside the app package. Existing Claude profiles stay where they are.
* Changed live artifacts to ask for approval at each MCP tool call when `mcpPersistentAlwaysAllowEnabled` is `false`, unless you provide the server (`managedMcpServers` or an organization plugin) and set the tool to `allow`.
* Changed macOS updates to install with no administrator prompt for standard users, where Claude was installed from the PKG of this release or a later one. To stop updates, set `disableAutoUpdates`. Where a configuration server is in use, that server must send the key too.
* Changed Cowork and Chat: when a plugin in the system `org-plugins` directory and a person's own plugin have the same name, the app loads only the plugin in the `org-plugins` directory.
* Fixed Claude being unable to open attachments and files it had created in chats and tasks started before an update, where a Claude profile is kept inside the app package, as existing Claude profiles on Windows Server 2022 are.
* Fixed Claude staying closed after an update on Windows Server. Starting with the next update, it opens again by itself through a short-lived Task Scheduler task.
* Fixed Chat and Cowork showing "Something went wrong" when a usage, spend or token limit stopped a reply. Limit and billing errors no longer offer Go back, which cleared the interrupted reply.

**v6.28899.6**

2026-11-20

Bundled Claude Code version: 2.1.330.

For administrators of SSH hosts: SSH helper version e7672c0ae0f00f48e6a334d0647132f6490a5f6c. SSH host launcher contracts: 1 (sessions), 2 (plugin commands).

**General**

* No user-facing changes.

**Code**

* Added message styles and sound to plugin themes. Sound plays only after you press the speaker in the session's title bar.
* Changed the Claude Code version that SSH hosts need to 2.1.330. If you install Claude Code on your SSH hosts yourself, or serve it from your own mirror, add 2.1.330 there before computers take this update. Until you do, updated computers can't start SSH sessions there and may not reach running ones.

**Cowork**

* Changed attachments on Windows: a file encrypted with EFS is no longer attached from a local drive other than the app's data drive, or from some sync folders. The app says it couldn't attach the file. The message or scheduled task goes ahead without it, and Claude is told.
* Changed connected folders on macOS and Linux to stay closed while the app can't open a folder that it has to check. Meanwhile, where file tools run on your computer, as in third-party deployments, tasks with a connected folder don't start. The error names the folder to fix.

**3P**

* Added `/resume` in a new SSH session on Amazon Bedrock, to continue a Bedrock-only Claude Code terminal session on the host. The session is copied to this computer.
* Changed new recurring tasks in a Code session, such as `/loop`, to run for up to 30 days instead of 7. On an SSH host they can keep using your provider with the app closed. Setting `scheduledTasksEnabled` to `false` turns off all scheduled tasks from each session's next start.
* Fixed the Cowork workspace failing to start, and organization plugins not loading, on Windows versions that keep Claude's data inside the app package, such as Windows 10 and Windows Server 2022.
* Fixed imported Code sessions being deleted without notice soon after the import when their last activity was older than `codeSessionRetentionDays`. The period now counts from the import, or from later activity.

**v6.28899.2**

2026-11-19

Bundled Claude Code version: 2.1.328.

For administrators of SSH hosts: SSH helper version e7672c0ae0f00f48e6a334d0647132f6490a5f6c. SSH host launcher contracts: 1 (sessions), 2 (plugin commands).

**General**

* Changed Claude Code's managed `allowedMcpServers` and `deniedMcpServers` back to how they were before 6.6395.0. In Chat and Cowork they don't apply to servers under Settings > Developer, so stopped servers run again. To apply them there, set `desktopMcpServersListScope` to `all` where you set them.
* Changed `PostToolUse` hooks in Claude Code's managed settings to no longer run for tool calls refused before the tool started, so logs that these hooks write lose those entries.
* Changed text typed while a page is loading to be cleared if you switch organization in another window. A first message that is waiting to send isn't sent, and a notice says so.
* Improved recovery from a failed Claude Code download: the app tries again on its own within minutes instead of waiting for a restart.
* Fixed a likely cause of brief freezes on Windows PCs with no Claude Code managed settings in the registry. If you add them, the app's own checks, such as allowed SSH hosts, can take about 6 hours to see them, not 30 minutes, unless the app is fully quit and reopened.
* Fixed a message in Chat or Cowork looking sent and then disappearing when you pressed Stop before Claude had read it. It now shows as Stopped, with Retry.
* Fixed Claude on Linux turning off hardware acceleration and showing a crash notice after a logout or shutdown.
* Fixed Claude staying closed after an update on Windows Server. Starting with the next update, it opens again by itself. This fix doesn't apply to third-party deployments.
* Fixed file previews and live artifacts: right-click opened no menu, pages stayed small when the app was zoomed in, Find showed no results after clicking in, and the keyboard could get stuck. F6 now returns to the app.
* Fixed MCP servers added to `claude_desktop_config.json` while the app is running being removed again, and a brief network error interrupting replies and uploads in progress.
* Fixed plugins turned on in Claude Code's managed settings on the device never installing when they have their own git repository. Sessions now fetch them in the background, unless nonessential traffic is off (`disableNonessentialTelemetry` in third-party deployments). This adds git and npm traffic.
* Fixed Quick Entry messages sometimes being lost without notice when sent while the main window was loading.
* Fixed remote MCP servers staying disconnected after a long outage such as a VPN drop. Most https servers are now retried in the background for about a day. In third-party deployments, this doesn't cover servers in `managedMcpServers`: the app tries those again when they're next used.
* Fixed sessions failing to start on Windows when the organization sets hundreds of tool rules, allows marketplaces with very many plugins, or a session has very many saved approvals.
* Fixed the window freezing when opening, resuming, or hovering a Code session or local Cowork task that contains very large connector results.

**Code**

* (breaking) Changed SSH sessions to ignore a project's plugin settings on your computer. Project- and local-scope plugins no longer reach the same path on the host (install them there or at user scope), and user-scope plugins the project turned off now do, unless managed or user settings stop them.
* Changed `allowedWorkspaceFolders` in local sessions so that Plan mode works. Claude can now read plans in Claude Code's `plans` folder, and write them there in Plan mode, though that folder is outside the listed folders.
* Changed Auto mode to ignore allow rules that run any package, such as `Bash(pnpm dlx *)`, so its safety check decides those commands. This covers `pnpm dlx`, `npm exec`, `yarn dlx`, `bun x` and `pnpx`. A rule that names the package, such as `Bash(pnpm dlx cowsay:*)`, keeps working.
* Changed files that Claude creates over SSH or WSL to follow a stricter login-shell umask. Other accounts may be unable to read them.
* Changed local file previews. Claude no longer runs code in a PDF, picture or video, and only looks at PDFs. Sites that an HTML or SVG file embeds or calls show as signed out. If Claude opened the file, it loads web content and follows links only after you choose Load web content or open it yourself.
* Changed sessions to start without environment variables that can change how Claude Code loads. The environment editor names any you saved and says where to move them.
* Changed SSH sessions saved in Auto, Accept edits or Bypass permissions to stay in Plan or Manual at launch if they moved there while the app was closed.
* Changed SSH setup to not connect to a Linux, macOS, or Git Bash host whose login wrapper, `ForceCommand`, or startup file drops or changes the first line that setup's first command prints. A banner printed before that line doesn't cause this. `ssh.log` on your computer shows what came instead.
* Changed the built-in browser so Claude can't use claude.ai or artifact pages in Code sessions at organizations with zero data retention for Claude Code. This doesn't apply to third-party deployments.
* Fixed a new session sometimes running an MCP server that had just been removed from `~/.claude.json`, when the app could not read that file. This fix doesn't apply to third-party deployments.
* Fixed edits on Sonnet 4.6, Opus 4.7 and newer models failing with "File has not been read yet" after a long conversation is compacted, for an unchanged file outside the project that Claude had already read in full.
* Fixed shell commands in zsh stopping with a "not found" error at a word that starts with `=`, such as `[ a == b ]`.
* Fixed SSH sessions failing to start with "The proxy setting isn't a valid URL" on a host whose `https_proxy` or `HTTPS_PROXY` is a host and port with no `http://` in front.
* Fixed the Terminal, Changes, Files and Rewind keyboard shortcuts doing nothing in a session opened in its own window.
* Fixed WSL sessions starting a `wsl.exe` process for every folder when listing files, which could slow down or freeze the computer.

**Cowork**

* Changed Record a skill to stop recording when the screen locks, the computer sleeps or, on Mac, you switch users. The recording waits for you to choose Done or Discard, and is discarded after an hour.
* Improved how soon a new task is saved, which makes it far less likely to go missing from the task list if the app closes unexpectedly just after the task was started.
* Improved steps that Auto mode stops: the collapsed step now says "Blocked", the line above a group of steps counts them, and a blocked file or agent step opens to show why.
* Fixed "Not enough disk space" appearing on macOS and Linux when the workspace update would have fit.
* Fixed a case where the workspace failed to start, and the app could restart to download and set it up again, after the computer went to sleep while the workspace was starting.
* Fixed Claude not finding your plugins and skills in scheduled tasks, and in other Cowork tasks that aren't open on screen, in third-party deployments.
* Fixed Claude reinstalling its workspace and restarting on Windows when the computer didn't have enough memory.
* Fixed Cowork and Chat failing at every start where `disableSideloadFlags` reaches Claude Code but the app can't read it first, as with a policy helper. A card now says so, and Try again continues without the desktop's plugins.
* Fixed Cowork sometimes failing to start on slower Windows and Linux computers.
* Fixed deleting a single Cowork task sometimes leaving part of its conversation on the computer.
* Fixed Global instructions opening empty and overwriting the saved instructions when the file could not be read.
* Fixed tasks on Windows sometimes failing to start when a task folder was briefly locked or unreadable.
* Fixed the workspace download failing when the computer went to sleep several times before it finished, and starting over when an app update was installed before it finished.

**3P**

* (breaking) Changed Auto mode, Code's default, on Gateway connections: your gateway's provider now runs the safety check. If no result comes back, Code waits five minutes for someone to pick Continue, then ends the turn. [Check your gateway](/docs/third-party/claude-desktop/gateway#gateway-requirements-for-auto-mode-checks), or [set `inferenceGatewayAutoModeServerChecks` to `false`](/docs/third-party/claude-desktop/gateway#turn-off-server-side-auto-mode-checks).
* Changed Auto mode where a Claude apps gateway serves your settings: sessions use the provider's check. Don't add `inferenceGatewayAutoModeServerChecks` to `gateway.yaml`, or the gateway won't start. To avoid the check, set `autoModeEnabled` to `false` in each policy, which turns Auto mode off.
* Changed Auto mode requests on Gateway connections to carry session details such as rules, folder paths, a user name and Git state. If the gateway refuses them with a 401 or 404, the turn fails. `false` in `inferenceGatewayAutoModeServerChecks` avoids this until Claude Code drops the built-in check.
* (breaking) Changed `userPluginMarketplacesEnabled`: when it's off, plugins kept in skills folders usually no longer load, so their hooks and servers stop. `/plugin-authoring` is off too. Plain skills still load. Only a local session with such a folder and no launcher shows a notice.
* Changed SSH sessions left running through this update where `userPluginMarketplacesEnabled` is off: Claude's questions and prompts go unanswered. When someone opens or messages a session, Claude Code restarts, and a running tool call and background shells are lost. Let work finish before updating.
* Added `autoModeRules`, which tells Auto mode in Cowork and Code what your organization trusts and what to block or allow. A model applies these rules, so a block isn't guaranteed. To keep the built-in rules, start each list with `$defaults`. A malformed value turns Auto mode off until you fix it.
* Added `sshHostSandboxUnavailable` (beta). Set it to `refuse` to stop new SSH sessions on all Windows hosts, and on other hosts where Claude Code's sandbox can't start. The key's help lists the cases it doesn't cover.
* Added an "Allow for all tasks" choice for tools of a plugin's remote MCP server, in Chat and in Cowork's Manually approve mode. It also covers unattended scheduled Cowork tasks, unless `mcpScheduledTaskApprovalLifetimeDays` is set. To turn it off, set `mcpPersistentAlwaysAllowEnabled` to `false`.
* Added Auto mode as a choice for Opus 4.6 and Sonnet 4.6 with Bedrock, Vertex AI, Foundry or a Claude apps gateway. People can pick it in Code, and in Cowork where `autoModeEnabled` is `true`. It isn't the default on these models. Setting `autoModeEnabled` to `false` ends Auto mode on every model.
* Changed `chatSessionRetentionDays` and `coworkSessionRetentionDays`: soon after updating, the app can permanently delete idle chats, with their artifacts, and Cowork tasks that older versions kept. To keep them, before updating, set all three periods to 3650 days in the configuration that sets them.
* Changed `chatSessionRetentionDays` and `coworkSessionRetentionDays`: when both are set, the app can also delete folders left by chats and Cowork tasks it has no record of, for example if the app stopped in a task's first seconds. A folder is deleted once it is unchanged for the longer of the two.
* Changed `chatSessionRetentionDays`, `coworkSessionRetentionDays` and Free up space: an idle chat or Cowork task no longer lasts one more period each time a person turns a connector or tool on or off. Renaming, pinning or moving it to a project no longer counts as activity. Sending a message does.
* Changed `egressProxyPacUrl` and system PAC files in local Code sessions, except on the Claude API. Where the script answers `DIRECT` for a GitHub host, tools can now skip your proxy, and fail if your firewall blocks GitHub. To keep a host on the proxy, have the script return your proxy for it.
* Changed `mcpPersistentAlwaysAllowEnabled`: when it's `false`, Claude now asks again before it reads or acts on a saved private-network site in the built-in browser.
* Changed `otlpResourceAttributes`: a `service.name` set there now replaces `claude-code-desktop` in what Code sessions send to your collector. Dashboards that filter on the old name stop matching. Cowork and Chat still send `cowork`.
* Changed Auto mode in Cowork on macOS and Linux. Where `autoModeEnabled` is `true`, its safety check, not an approval card, now decides whether Claude can save a skill, request a folder or change a scheduled task. A folder outside `allowedWorkspaceFolders` is still refused. Windows keeps the card.
* Changed Plan mode, which Claude can enter by itself, on Opus 4.6 and Sonnet 4.6 with Bedrock, Vertex AI, Foundry or a Claude apps gateway. Auto mode's safety check now decides on shell commands instead of asking. To keep prompts, set `autoModeEnabled` to `false`. That ends Auto mode on every model.
* Changed scheduled Cowork tasks to stop at 10,000 turns instead of 100, so long tasks can finish. A task stuck in a loop can use far more tokens on your provider. `inferenceMaxTokensPerWindow` with `inferenceTokenWindowHours` stops it, but cached tokens don't count toward that limit.
* Changed the built-in browser (`builtinBrowserEnabled`) where Auto mode is available: each click and drag now goes to Auto mode's safety check, in every permission mode. Your provider runs each check, which adds usage. A click is refused if the check gives no verdict.
* Changed the built-in browser in Cowork (`builtinBrowserEnabled`) to hide recognized password, one-time code, card and Social Security number fields from Claude. Screenshots show grey boxes, and page text leaves them out. It can miss fields, and screenshots still show numbers that a page prints.
* Changed the Up arrow in an empty message box to move focus to the last message in Chat and Cowork. Cmd+Up (Ctrl+Up on Windows and Linux, after Insert+3 with JAWS) now brings back the last prompt.
* Changed what happens when a person's MCP server from `claude_desktop_config.json` or an extension has the same or a similar name as your organization's. Your organization's server is now used in Chat, Cowork and Code. The person's stays off, and the app says why. Renaming it there brings it back.
* Improved recovery from "Prompt is too long" in Cowork, Chat and Code when one reply's tool results overfill the context window. Claude now compacts without the largest results and goes on, or the next message works. Scheduled tasks, very large PDFs and some gateways can still end the session.
* Improved the error people see when they click Connect on a managed connector's page and your server answers with HTTP 403. If the response body is a JSON-RPC error, the error can now show its message, so you can tell them whom to ask. Any other body shows the usual error.
* Fixed `allow` not removing the prompt for MCP tools of plugins from `allowedPluginMarketplaces`, in Chat and in Cowork's Manually approve mode. Set it in `orgPluginSettings` or a `policy-only` entry under the server's exact name. An `allow` already set applies when you update, so check yours first.
* Fixed responses from a gateway being cut off after about 5 minutes of silence, however high `inferenceStreamIdleTimeoutSec` was set. On the Code tab, values above 900 seconds add nothing.

**v6.6395.1**

2026-11-18

Bundled Claude Code version: 2.1.326.

For administrators of SSH hosts: SSH helper version 13047a5194346a68538f5525406bf5f861013d73. SSH host launcher contracts: 1 (sessions), 2 (plugin commands).

**General**

* No user-facing changes.

**Code**

* No user-facing changes.

**Cowork**

* No user-facing changes.

**3P**

* No user-facing changes.

**v6.6395.0**

2026-11-17

Bundled Claude Code version: 2.1.326.

For administrators of SSH hosts: SSH helper version 13047a5194346a68538f5525406bf5f861013d73. SSH host launcher contracts: 1 (sessions), 2 (plugin commands).

**General**

* (breaking) Changed Claude Desktop on macOS to ignore a user-level configuration profile where a machine (computer-level) profile exists. Before updating, move settings you still need, including retention periods, to the machine profile. Afterward, the diagnostic report lists the settings lost.
* Changed approval shortcuts to need a second press when keyboard focus is outside the approval card. The first press moves focus to the button. Press the same key again after a moment to confirm.
* Changed local MCP servers added under Settings > Developer: Claude Code's managed `allowedMcpServers` and `deniedMcpServers` now apply to them in Chat and Cowork too, not only in Code. A refused server stops after the update, and a notice says so.
* Changed sessions to wait for the Claude Code download after an app update, instead of starting a much older copy left on the computer. In third-party deployments only Code sessions wait, and an older copy still starts if the download doesn't finish in time.
* Removed the Transcript text size setting. Transcripts now read at one size. Use zoom to make them larger.
* Fixed dictation sometimes dropping your last words after you stop it.
* Fixed keys and pastes being entered twice on macOS, in Claude and sometimes in other apps, while another app was intercepting Claude's keyboard input.
* Fixed MCP servers added in Claude Desktop, and desktop extensions, staying available in open Cowork and Code sessions after an admin turned them off in the admin console. This fix doesn't apply to third-party deployments.
* Fixed menu shortcuts doing nothing or showing the wrong keys on German, French, Swiss and other non-US keyboard layouts on macOS and Windows, and letter shortcuts such as Ctrl+K doing nothing on Russian, Greek, Arabic, Hebrew and Thai keyboards on Windows and Linux.
* Fixed React and Mermaid file previews loading forever when the network blocks the preview host. After 20 seconds they now name the host and offer View source and Try again.
* Fixed the app ignoring Increase contrast on macOS and contrast themes on Windows. A change to the setting takes effect the next time the app starts.
* Fixed update problems: Check for Updates saying nothing when a download failed, some updates that Windows refused not being retried after the computer restarts, a failed newer download putting off the automatic restart, and one cause of Macs coming back on the same version after an update restart.
* Fixed windows on macOS 27 sometimes staying frozen or blank after switching between windows that cover each other.

**Code**

* Added iPhone Duo support to the iOS Simulator pane: test your app on an iPhone Duo simulator and fold it closed, half open, or open. Requires Xcode 27.1 or later (not yet in third-party deployments).
* Changed admin restrictions on the built-in browser and saved SSH passwords to be remembered from an earlier launch, so they hold while your organization's settings load or can't be reached. This doesn't apply to third-party deployments.
* Changed Auto mode to ignore some wildcard shell allow rules, such as ones that name no program or that start with `$HOME`, in managed settings too. The safety check then decides those commands.
* Changed sandboxed shell commands: after each one, a symlink that appeared in a repository's `.git` folder during the session is renamed to `.<name>.claude-sandbox-quarantine-<id>`, or deleted if the disk is full or the name too long. To keep one, rename it back once no session uses the repository.
* Changed worktree sessions to stop updating your local base branch, and your checkout's files with it, in the background. Use `git pull` to update that branch.
* Fixed "Archive all" and "Delete all" ending an SSH task that was still running after the app quit or updated, with no warning.
* Fixed a case where the iPhone Duo simulator ignored taps shortly after the phone was closed.
* Fixed a half-written reply being lost when the app quit while Claude was responding.
* Fixed an automatic archive deleting new, uncommitted files written in a session after its pull request merged.
* Fixed Auto mode being offered again at launch when your organization turned it off and its settings couldn't be loaded. This fix doesn't apply to third-party deployments.
* Fixed messages queued before quitting occasionally going missing after the app restarts.
* Fixed resumed sessions losing earlier conversation history when Claude Code ran low on memory, and losing recent turns after a crash when the previous turn ended with an empty reply.
* Fixed Settings > Storage offering to remove a worktree with a detached HEAD, which could lose commits that aren't on any branch.
* Fixed SSH sessions losing their conversation, and the message you had just sent, when Claude Code was started on a host whose home folder was not back yet.
* Fixed the app deleting the files a session with no folder left behind after it moved to a folder.
* Fixed the last words of a dictated message being left out when it was sent with the microphone still on or right after stopping it.

**Cowork**

* Added a prompt on macOS to keep a folder connected to a cloud session when the folder is renamed or moved, so you don't have to connect it again.
* Changed the card where Claude asks to delete a scheduled task: it now warns that sessions the task started may be removed too, and Delete needs a click instead of Enter.
* Changed website permission cards to show Deny first and the main Allow button last, so the first button that Tab reaches is now Deny.
* Removed Ghostscript, so Claude can no longer convert or render `.eps` and `.ps` files, or run `gs`, `ps2pdf` or `pdf2ps` (for example to shrink a PDF).
* Fixed computer use on macOS often refusing clicks and typing when it could not read an app's window, and refusing Command-A in the file name box, forward delete, shift-click and the expand arrow while a Save dialog is open. Input is still not sent to an app that is not responding.
* Fixed Cowork asking for a new sign-in when a firewall, proxy, or VPN blocked the sign-in request.
* Fixed scheduled tasks' attached files: the automatic move to the cloud skipped some tasks, cloud tasks couldn't read a file after it was attached to another chat, and removing an unreachable trusted folder took files from other tasks. On Windows, a task with a web download can still stay local.
* Fixed shell commands stopping after about 3 minutes when Claude asked for a longer time limit, up to 10 minutes.
* Fixed some tasks showing "This page ran into a problem" each time you opened them, when their saved history held an incomplete entry.
* Fixed tasks on Windows showing "Something went wrong" instead of starting when many plugins are enabled.
* Fixed the app sometimes quitting and relaunching itself on Windows and Linux when Cowork was slow to start.
* Fixed the built-in browser carrying on with its remaining batched actions after you stop a cloud task.
* Fixed the workspace failing to start: on Windows after its virtual machine had stopped unexpectedly, and with "Claude Code setup failed" when the computer blocked the app from rewriting an unused file in its data folder.

**3P**

* Added a side panel in Cowork and Chat that keeps a connector's interactive app open next to the conversation.
* Added an automatic restart for tasks on Linux SSH hosts. If the app closes in a crash, an update or similar and Claude Code ends mid-task, the app restarts it when it next reaches the host. It continues in the saved permission mode, with nobody at the computer. A normal quit prevents this.
* Changed `allowedWorkspaceFolders` in local Code sessions: Claude can now use the Read tool on a long tool result that its own session saved, though that file lies outside the listed folders.
* Changed `builtinToolPolicy` and `disabledBuiltinTools` to use the tool name `SetGoal` in place of `ProposeGoal`. Entries that say `ProposeGoal` are still accepted.
* Changed `remoteFileDownloads` (beta): when unset, it now allows all but blocked file types from SSH hosts and WSL in Code. Device policy for this app, a configuration server, Admin Console or managed Claude Code settings keep it `limited`. A script-installed file doesn't, so set `limited` in it.
* Changed an `environment` list under `autoMode` in Claude Code's `managed-settings.json` to replace the built-in entries, as it does in a terminal, so Auto mode may judge some actions differently. To keep those entries, add `"$defaults"` to the list.
* Changed Code-tab preview pages to follow `coworkEgressAllowedHosts` while `builtinBrowserEnabled` is off, its default. With a list other than `*`, even an empty one, content from unlisted hosts stops loading and a notice says so. Loopback addresses always load. An unset list changes nothing.
* Changed first-time sign-in where Claude Code's managed settings, such as `forceLoginMethod`, restrict it. Someone with no third-party setup yet can't use a Claude API key, and can't use Claude Console sign-in if those settings require another method. Setups in use and other providers keep working.
* Changed SSH sessions to skip an `mcp_tool` hook that calls a `managedMcpServers` server on the person's computer. The action then gets only the usual permission check. To keep the hook, set the tool's exact name to `allow` in the server's `toolPolicy`. Cowork and Chat then stop asking for that tool.
* Changed the `.mobileconfig` export in Setup to a machine (computer-level) profile. On a Mac with a machine profile, Claude now ignores a user-level profile. A connection set only at user level stops working, and Claude usually opens the claude.ai sign-in page. Move it to the machine profile first.
* Changed the token limit set with `inferenceMaxTokensPerWindow`, and the figures in Settings > Usage, to also count Auto mode's built-in safety check and requests that were stopped. People reach the limit sooner, most of all in Auto mode.
* Removed the 100 MB limits on project files, attached files and output files in an export (`claudeAiImport.exportEnabled`). An export can now hold up to 20 GB of files, the most an import accepts. A file or sub-folder that can't be read no longer leaves out all of a project's files.
* Fixed "Merge into existing" leaving an imported project's memory behind. The memory now comes into the project that you keep. Projects already merged on an earlier version don't get that memory back.
* Fixed `autoModeEnabled` turned off from a configuration server or Admin Console having no effect on a running app until a relaunch. Running sessions now leave Auto mode. The app still asks for a restart.
* Fixed `coworkSessionRetentionDays` and `chatSessionRetentionDays` deleting some Cowork tasks and chats up to one retention period late on Amazon Bedrock with IAM Identity Center and Vertex AI with Google sign-in. The app can delete overdue ones soon after the update. Free up space now offers them.
* Fixed `cp` being refused when copying a single file out of a read-only folder, such as a plugin's own folder or one that `allowedWorkspaceFolders` marks as read-only.
* Fixed a web filter's block page signing people out of AWS IAM Identity Center on Bedrock. When such a page stops a new sign-in, the app now names the AWS hosts to allow.
* Fixed remote connectors asking to reconnect when a network or proxy error kept their background sign-in renewal from finding the sign-in server. The app now keeps the sign-in and tries again.
* Fixed sessions with many images on Vertex AI stopping at the 30 MB request limit. Claude now compacts the conversation and goes on.
* Fixed SSH sessions on Linux and Mac hosts refusing file work under `allowedWorkspaceFolders`, or in a worktree after a reconnect, with the app closed or the computer asleep. The host now uses the folders the session started with, so a tighter list reaches a running session only when the app is back.
* Fixed Web search showing as "Blocked by your admin" under Connectors where your organization replaces it with its own search connector. A web tool listed in `disabledBuiltinTools` now has no row there, so Connectors doesn't show that it is off.

**v5.11492.5**

2026-11-13

Bundled Claude Code version: 2.1.325.

For administrators of SSH hosts: SSH helper version 87375cc7c944eb9d45c8d9267edc70a4b4827961.

**General**

* No user-facing changes.

**Code**

* Changed sandboxed shell commands on macOS and Linux: most ask first in Manual and Accept edits, and Auto mode checks many of them. A routine can stop at a prompt. To undo this, add `"autoAllowBashIfSandboxed": true` to the `sandbox` block of `~/.claude/settings.json`, creating it if needed.
* Changed sandboxed shell commands so that `git worktree add`, `move` and `remove` fail, as does a commit in a worktree the session was not started in or given.
* Changed some shell allow rules that name a variable, such as `Bash(NODE_ENV*)`, to stop matching, so those commands ask for approval.
* Changed workflows in local sessions to pause at your Claude plan's usage limit and continue after it resets, if the reset is within a day and Auto-continue when limits reset is on.
* Fixed a session staying busy after another of your sessions sent it the same message twice or many messages at once.

**Cowork**

* No user-facing changes.

**3P**

* Changed certificate checks: under a company CA that limits DNS names, a certificate with IP addresses but no DNS name is refused if its common name is an IP address or a domain the CA does not allow. Turns to such a gateway fail until its certificate lists an allowed DNS name.
* Changed most shell commands in Claude Code's sandbox (default on managed macOS and Linux) to ask first (see Code). To undo, add `"autoAllowBashIfSandboxed": true` to the `sandbox` block of its `managed-settings.json` (SSH: on the host). A new file needs top-level `"parentSettingsBehavior": "merge"`.
* Changed nothing about shell prompts in a deployment that runs every session on a server (not an SSH host) and none on the device: that server runs its own Claude Code, not the app's. Keep `autoAllowBashIfSandboxed` out of that server's managed settings, or it refuses to start sessions.
* Fixed sessions failing to start on Windows when the organization's managed settings are very long, for example a long model list or many allowed hosts.
* Fixed turns failing when a gateway answers with 403 for an expired token from a credential helper, or for a sign-in past its stated expiry. Claude now gets a fresh token and retries.

**v5.11492.2**

2026-11-13

Bundled Claude Code version: 2.1.321.

For administrators of SSH hosts: SSH helper version 87375cc7c944eb9d45c8d9267edc70a4b4827961.

**General**

* No user-facing changes.

**Code**

* No user-facing changes.

**Cowork**

* No user-facing changes.

**3P**

* No user-facing changes.

**v5.11492.0**

2026-11-12

Bundled Claude Code version: 2.1.321.

**General**

* Added Developer > Export Configuration Template, which exports ADMX and Profile Manifest policy templates for the settings of standard Claude Desktop, third-party inference, or both.
* (breaking) Changed the built-in browser and preview panes to send a client certificate only to sites that device management lists in `builtinBrowserClientCertificateHosts`. A site that requires one stops loading there until it is listed. Behind a proxy that asks for one on every site, use `*`.
* Changed `builtinToolPolicy`: `ask` rules with arguments, such as `Bash(curl *)` in Code or `Read(~/.ssh/**)`, now show the approval prompt on devices with their own Claude Code managed settings, unless those settings set `allowManagedPermissionRulesOnly`.
* Changed automatic restarts for updates on macOS to wait while the keychain is locked, for up to 72 hours. A locked keychain doesn't delay restarts timed by `autoUpdaterEnforcementHours` or `installedUpdateEnforcementHours`.
* Fixed a likely cause of brief freezes on Windows when opening a session or answering an approval after its notification had left the screen.
* Fixed Claude reopening as a blank window on Windows after it was closed while minimized.
* Fixed Claude Setup on Windows offering people without administrator rights an install that removes their working MSIX install of Claude; it now opens that Claude instead.
* Fixed Code and Cowork losing a Claude.ai sign-in when a company proxy or gateway answers its background renewal with a JSON error.
* Fixed edits to an artifact being lost when you left your chats or Cowork tasks within a few seconds of typing.
* Fixed the app on macOS restarting by itself after ten idle minutes to install an update while the keychain was locked, which left it unable to read its stored secrets until the next restart.
* Fixed the import from Claude (third-party) leaving out scheduled tasks, projects with no session, and accepted project instructions from a Claude Desktop export that the user confirmed as their own.

**Code**

* Changed Auto mode in local Code sessions: a session that Claude started can now start more sessions for its task with no approval, if Auto's check allows it. The limits are 10 per message you type and 5 at once.
* Changed local, SSH and WSL Code tab sessions, except scheduled runs, to ask before using a connector tool that the organization limits to "Needs approval" in claude.ai, in every permission mode. Outside Auto and plan mode the prompt can offer "Allow for this session". Not in third-party deployments.
* Changed SSH sessions on the built-in SSH library, including with `sshTransport` (beta) set to `builtin`: on Mac and Linux hosts, MCP servers from `claude_desktop_config.json` now run under Claude Code on the host, as they do over OpenSSH. They follow the host's MCP rules and stop with the session.
* Changed which `cleanupPeriodDays` the app follows: one set on the computer in Claude Code's managed settings now counts if server-managed settings set none and the person's own (default 30 days) isn't shorter. Not in third-party deployments.
* Fixed a rare case on Windows where ending an SSH sign-in could close an unrelated program.
* Fixed an administrator's `env` values for tool and workflow variables in Claude Code's managed settings being ignored in local sessions when the computer already set the same variable.
* Fixed local scheduled tasks and Remote Control sessions with no model of their own ignoring the `model` in an organization's Claude Code managed settings. Not in third-party deployments.
* Fixed most automatic SSH connects over the built-in SSH library sending phone sign-in prompts again and again while nobody is at the computer. These connects now try the SSH key alone, and a host that needs more waits until the person is back.
* Fixed new sessions starting in Manual when settings make Don't ask the default permission mode.
* Fixed Rewind saying a code restore had failed, and offering another try, while the first restore could still be changing files.
* Fixed SSH and WSL tasks staying interrupted when Claude Code was lost while an automatic message was waiting, and messages to an SSH task running while the app was closed waiting 30 seconds or longer; in most cases they now reach Claude at once.
* Fixed SSH sessions getting no worktree, and working in the real checkout, on hosts where Git is only on the login shell's PATH (nix, conda, Homebrew on Linux).
* Fixed SSH sessions getting stuck, asking for approval again, or running a connector's tool twice or late after the app quit, updated or lost its connection while the tool was being called.
* Fixed SSH sessions whose key stops being accepted redialling so often that the server blocked the computer's address, and sessions behind a proxy command or jump host that is slow after a wake staying on "Reconnecting" instead of reconnecting by themselves once you are back (Mac, Linux).
* Fixed the model menu offering models outside an administrator's managed-settings `availableModels` list when a user or project settings file listed others. Not in third-party deployments that set `inferenceModels`.
* Fixed Try again in SSH and WSL sessions sending the words "Try again" instead of your message, after Claude Code stopped before reading it.

**Cowork**

* Added Download to the menu of files from tasks that run on your computer, so you can save a copy wherever you choose.
* Changed connecting a folder by its path to a task that runs on your computer: Claude now refuses a path that goes through a link inside a folder such a task uses, if the link leads outside that folder. Choose the folder where it really is, not a link to it.
* Changed GitHub access in tasks with restricted network access to clone and fetch only. In these tasks, `git push`, Git LFS and SSH remotes no longer work. Deployments that use the organization's own model provider see no change.
* Changed what commands Claude runs can do on `registry.npmjs.org`, `registry.yarnpkg.com` and `crates.io`: downloads and `npm audit` still work, but publish, login and other requests are refused. Not affected: tasks whose Domain allowlist is "All domains", and third-party deployments.
* Improved ejecting external drives on macOS: Claude now tries to release a drive shortly after a command on it ends, so that you can eject the drive while Claude is open.
* Fixed a connected folder that you renamed, moved or deleted coming back as an empty folder the next time Claude ran a shell command.
* Fixed a Cowork task or third-party chat staying blank, with no reply or notice, after safeguards flagged a message.
* Fixed a task that kept asking before each web search after the administrator lifted an `ask` on web search.
* Fixed attached files missing from new copies of Cowork and Chat sessions from an earlier organization or another Claude profile, and file cards and files from earlier turns not opening in copies. Also fixed new imports from an export file failing at every message behind some inference gateways.
* Fixed Cowork tasks going missing on Windows 11 and later after Claude switched back to an earlier copy of its data. Third-party deployments are not affected.

**3P**

* Added `autoModeClassifierModel`, which chooses the model for Auto mode's built-in safety check in Code and Cowork. Actions your provider reviews itself don't use it. If unset, Claude Code chooses the model. A device's `CLAUDE_CODE_AUTO_MODE_MODEL` environment variable no longer counts in Code.
* Added `builtinBrowserClientCertificateHosts`: the sites that get a client certificate in the built-in browser and preview panes. Behind a proxy that asks on every site, use `*`. Only machine-wide device management can set it. On Linux, or as a Windows policy's only key, add it after updating.
* Added `deploymentLogo`, which shows your organization's logo beside the organization announcement. Paste a PNG image as a base64 `data:` URI. Update all devices before you put it in a device profile.
* Added `enforceConsoleSignInOrgList` (device profile only): when on with `forceLoginOrgUUID` set, only listed organizations can use Claude Console sign-in, so add your Console organization's ID first. Off or unset, others still work with a log warning. The block announced earlier now needs this key.
* Added `remoteFileDownloads` (beta), which controls which files users can download from an SSH host or WSL in Code sessions. When it is unset, users can download documents, images and small text files. Read its help before you set it in an MDM profile: devices can lose settings or WSL sessions.
* Added `sensitivityLabels` to the configuration reference. On the built-in Microsoft 365 entry of `managedMcpServers`, it blocks OneDrive and SharePoint files and Outlook email that carry the Microsoft Purview labels you list. Update first: versions before 5.1231.0 block only files, or nothing.
* Added a Minimize button to the Terminal, Browser, and side chat panes in the Code tab. The Browser pane has it only with `builtinBrowserEnabled` on.
* Added Mermaid diagrams for `mermaid` code blocks in replies and Markdown file previews in Chat, Cowork, and the Code tab.
* Added Web search and Web fetch under Connectors in the + menu and in Customize > Connectors. Each person can set either one to Always ask or Blocked, but can't loosen `builtinToolPolicy` or `disabledBuiltinTools`. On Bedrock, only Web fetch is listed.
* (breaking) Changed the built-in browser and preview panes to send a client certificate only to sites in `builtinBrowserClientCertificateHosts`. With `builtinBrowserEnabled` on, a site that requires one stops loading there until you list it. Gateway and connector connections are not affected.
* Changed `allowedWorkspaceFolders` on Windows SSH hosts: sessions and Claude's file tools now refuse a junction or folder link in an allowed folder that leads outside the list. To keep using it, add the folder it leads to.
* Changed `autoUpdaterEnforcementHours` and `installedUpdateEnforcementHours`: with no number set, the restart on macOS now waits while the keychain is locked, for up to 72 hours, so that a saved provider API key still opens afterwards. With a number set, a locked keychain doesn't delay it.
* Changed `claudeAiImport.automatic3pImport`: most Cowork and Chat sessions it copies from this version on now continue at the user's first message, with no "Continue this conversation?" prompt. Code sessions and sessions copied by earlier versions still ask.
* Changed a connector tool set to `blocked` through device management to take effect without a restart. At the app's next configuration check (every 10 minutes by default), open sessions refuse it. This covers connectors that the app itself connects to.
* Changed connectors on a Claude apps gateway: some people need to reconnect theirs once after this update. This can happen on a computer login that several people share, or on one that used another sign-in method before the gateway.
* Changed connectors that the app itself connects to: in Auto and bypass modes, a tool set to `ask` now shows the approval prompt whether the policy names the connector by name or by URL. In an unattended scheduled run, the tool does not run unless a person approves it.
* Changed the Code tab's model menu when `inferenceModels` is set: an `availableModels` list in a Claude Code settings file, managed or not, no longer greys out models, unless Claude Code's managed settings name a policy helper.
* Removed the in-app deprecation warning about `coworkTabEnabled`, `chatTabEnabled` and `chatAdvancedFileAnalysisEnabled`. Versions 4.16336.0 to 5.1231.2 can still show it from November 17, 2026. From 4.16336.0 on, the app stops reading these settings at 12:00 PM PT on December 17, 2026.
* Updated the help for `orgPluginSettings` and `managedMcpServers`: write a plugin server's name exactly as the plugin declares it, capitals included.
* Fixed `claudeAiImport.automatic3pImport` dropping Auto mode from scheduled tasks. From this version on, a copied task on Auto or Skip all approvals arrives on Auto. If the task was switched on, it runs in Auto. Cowork tasks need `autoModeEnabled` set to `true`. Code tasks need it unset or `true`.
* Fixed `claudeAiImport.automatic3pImport` leaving behind sessions imported from a file or folder, and projects and scheduled tasks brought from another computer with "Import as my own". Computers that already ran the copy get those projects and tasks at their next launch, with the tasks turned off.
* Fixed scheduled tasks copied by `claudeAiImport.automatic3pImport`: History now lists their earlier runs, and a Cowork task can open its own task folder when its prompt gives the full path. Tasks copied by earlier versions do not change.
* Fixed sessions stuck on "Authentication failed" after a slow sign-in refresh. Claude now asks you to try again in a moment and keeps your message.
* Fixed the Setup window showing Unified Claude on for a configuration that leaves only Code on. Until December 17, 2026, saving, exporting or importing such a configuration in Setup writes `desktopHome` as `off`.

**v5.1231.2**

2026-11-10

Bundled Claude Code version: 2.1.321.

**General**

* No user-facing changes.

**Code**

* No user-facing changes.

**Cowork**

* No user-facing changes.

**3P**

* No user-facing changes.

**v5.1231.0**

2026-11-10

Bundled Claude Code version: 2.1.321.

**General**

* Added run status to scheduled tasks that run on your computer, in Cowork and Code. A task's card can now say "Last run failed", "Last run failed, will try again", "Needs input" or "Didn't run", or why a run that is due hasn't started, such as "Waiting for its previous run to finish".
* Changed Claude on Windows so that it can stop at launch with the message "Claude could not start" when another program keeps using a file that Claude needs. When Windows starts Claude at sign-in, it stops with no message. Close other programs or restart the computer, then open Claude again.
* Changed Claude on Windows to keep its data in `%LOCALAPPDATA%\Claude-Data`: new installs start there (Windows 10 21H2 or later and Windows Server 2022, as on Windows 11), and existing data moves there on Windows 10 21H2 or later. The Microsoft Store version and third-party deployments are unchanged.
* Changed computer use on Windows to need the "Use system shortcuts" permission before it presses the Windows key with Tab, a number key or a symbol key.
* Changed file opening to refuse Windows file types that install or apply something at a double click (.msix, .appx, their bundles and encrypted forms, .msu, .ppkg, .xbap, .gadget, .sct, themes, styles and troubleshooter packs).
* Fixed a file sometimes being lost on Windows when two files with the same name were saved to Downloads at the same moment.
* Fixed an artifact in the side panel reloading when reopened within a few minutes of using Refresh on it, which could lose unsaved edits.
* Fixed an occasional crash on Linux when typing after the built-in browser was hidden.
* Fixed Claude being unable to read or act on pages in the built-in browser for some signed-in accounts until they signed out and in again.
* Fixed Claude Setup refusing to install with "Trusted app installs must be enabled" on Windows 11 24H2 and later where Windows itself allows the install. When Windows blocks apps from outside the Microsoft Store, the message now also gives the address of the Windows deployment guide.
* Fixed emailed sign-in links doing nothing when clicked again after a failed sign-in attempt.
* Fixed Run on startup not starting Claude at sign-in on Windows (Microsoft Store and other MSIX installs).
* Fixed scheduled task notifications saying "Scheduled task completed" when the run went on without a step. They now say "Scheduled task skipped a step" when the step needed your approval and nobody was there to give it, or "A safety check blocked a step" in Auto mode.
* Fixed the first "Sign in again" after a launch not renewing the Code tab's and Cowork's saved credentials.
* Fixed the saved sign-in being lost when a proxy answered its renewal with a "200 OK" of its own, and sessions failing to start while still signed in when a proxy or Wi-Fi portal answered a sign-in renewal with a web page.
* Fixed the window staying blank for a long time after a page stopped responding, on Windows and macOS.

**Code**

* Changed MCP servers added in the desktop app, desktop extensions included, to follow the MCP allow list, deny list and plugins-only setting in an administrator's Claude Code managed settings, in Code sessions on this computer. The session's MCP list says which servers are kept out.
* Changed SSH sessions on Mac and Linux behind several jump hosts: once a jump host has asked you for a password or code in this version, a dropped session no longer redials it over and over. It retries rarely and tells you to sign in.
* Changed the app on third-party deployments to stop updating your checked-out base branch in the background after it makes a worktree for a session. Use `git pull` to update that branch.
* Changed worktree sessions on SSH and WSL hosts: a folder whose `.git` Git can't use is now refused in most cases, and the card says why. Such a session used to start without a worktree.
* Fixed an SSH session that could miss a new sign-in made while the app was re-attaching to it, and stop later with an authentication error.
* Fixed deleting a session leaving files on disk: the oldest of over 1,700 earlier conversations, saved command output and temporary files after Claude moved to another folder mid-session, and on Windows the conversation file after the app had moved its data to a new folder by copying it.
* Fixed file edits on network paths (UNC shares, WSL folders, `/net` mounts) that could change only the first of several matches, replace a whole file, or delete or overwrite a notebook's first cell.
* Fixed pull request status, checks, and auto-fix failing with "HTTP 401" for GitHub Enterprise Server hosts behind an authenticating proxy that the GitHub CLI can pass.
* Fixed running sessions staying in Auto mode after a device policy turned it off, and added a notice when Claude Code takes a session out of auto mode on its own, saying if an admin's policy did it, or that the app couldn't check why.
* Fixed the automatic local cleanup on Windows not removing older sessions' records and unsent messages from folders that an earlier move of the app's data left behind, for organizations with the Claude Code + Cowork HIPAA configuration.
* Fixed the Code tab freezing when many sessions are open.

**Cowork**

* Changed Cowork so that edits Claude makes to a session's CLAUDE.md no longer update your global instructions. To change them, use Settings.
* Fixed a comment you were typing on a file being lost when Claude sent an updated version of that file.
* Fixed a crash when many pending approval requests closed at once.
* Fixed an earlier Cowork task not opening, with no message, on a computer that can't run Cowork. The task now opens read-only and says why.
* Fixed Automatically approve not switching on in a Cowork task right after you pick a model that can run Auto. The switch now works at once, without sending a message first.
* Fixed prompts in imported sessions: "Go back" on the first-message prompt showed your message as sent instead of returning it to the message box, and "Continue" or "Trust and resume" could send an earlier message a second time if the prompt was left unanswered and the session reopened.
* Fixed the automatic local cleanup on Windows not removing older tasks, uploads and cached project copies from folders that an earlier move of the app's data left behind, for organizations with the Claude Code + Cowork HIPAA configuration.
* Fixed your own message losing characters such as underscores and asterisks when copied with its Copy button and pasted back into an empty message box.

**3P**

* Added "Allow for 30 days" to the prompt shown before a scheduled Cowork task deletes files in one of its own folders. Later runs can then delete there without asking. `mcpScheduledTaskApprovalLifetimeDays` sets the number of days, and `0` turns the option off.
* Added `organizationAnnouncement`: a message from your organization that each person can close, shown as a card on the start screen or as a dialog. It shows again when you change its `id`, or its text if it has no `id`. Update all devices before you put it in a device profile.
* Added a warning when other Claude Code managed settings on a computer override this app's policy there. The diagnostic report shows it with the fix, local Code sessions show a notice, and your OTLP collector gets an event.
* Changed `autoModeEnabled` set to `false` through device management to take effect without a restart. At the app's next configuration check (every 10 minutes by default), running Cowork tasks and Code sessions, except WSL sessions, leave Auto mode and say so.
* Changed `claudeAiImport.automatic3pImport` to keep Cowork projects' descriptions and folders, and Cowork sessions' folders. The folders are connected again without asking the person, so Cowork can read and change their files as before the move. Copies made by earlier versions don't get them back.
* Changed `managedMcpServers`: a local server can leave out its own `command` if `platformOverrides` names only `win32`, `darwin` or `linux`, each with a `command`. It runs only on those systems. Update all devices first: older versions drop it, and block plugins' MCP tools if that empties the list.
* Changed Code sessions on Windows under an organization's configuration to ask before starting a project's dev server in the Auto and Bypass permission modes, as on macOS and Linux.
* Changed Cowork tasks in Auto mode to wait for Auto mode's check before each shell command, usually one more request to your provider. A command that the check blocks, or cannot check, does not run.
* Changed each model ID in `inferenceModels` to allow only the version it names, so `claude-opus-5` no longer also allows `claude-opus-5-5`. On the Claude API, a list of only retired Opus 4 or 4.1 models no longer starts sessions. List a current model.
* Changed scheduled tasks to retry a run that fails on a server error from your provider or gateway, such as 500 or 529, before Claude responds. Retries end six hours after the first failure. One refused token renewal no longer ends a sign-in through your gateway or identity provider.
* Changed sessions and scheduled tasks saved on a model that `inferenceModels` doesn't list to run on the default model, which is the first model in the list.
* Changed Sign in with Google on Vertex AI: hooks, MCP servers on the computer and commands in the Code tab that call Google Cloud now need the person's own Google Cloud credentials on that computer, for example from `gcloud auth application-default login`.
* Changed the credential, client-secret, headers and environment helpers set in managed configuration to start in `/` on macOS and Linux and in `System32` on Windows. A helper that reads or writes a file by a relative path must now use its full path.
* Changed what an unset `desktopHome` does where only Code is on. Versions 4.4212.0 to 4.23118.1 turn on Unified Claude there from 12:00 PM PT on November 10. This version waits until 12:00 PM PT on December 17, 2026. To keep only Code, set `desktopHome` to `off` wherever your settings come from.
* Removed the "Open external link" confirmation for most links to other websites, on third-party deployments too. It still shows for some links, such as private IP addresses, names ending in .local or .internal, punycode (xn--) host names, and email or phone links. No setting brings it back.
* Removed the Chat, Cowork and Advanced file analysis switches from the Setup window, starting 12:00 PM PT on November 10, 2026. The Unified Claude switch, which sets `desktopHome`, takes their place.
* Fixed `claudeAiImport.automatic3pImport` dropping project pins, sidebar groups and artifacts' earlier versions, and copying nothing when the computer had no earlier sessions. Computers moved by an earlier version get these once, at their next launch. Scheduled tasks copied then run if they were on.
* Fixed a saved provider API key on macOS not being read at launch when the first of two keychain prompts was closed and the second was answered, or when a device management tool opened Claude with the root account's home folder.
* Fixed Auto mode blocking every action it checks in sessions on a Fable or Mythos model when the model list has no Sonnet 5 and no Opus entry tagged with `anthropicFamilyTier`. The check now uses a listed Opus 4.5 or newer.
* Fixed connector tools set to `ask` in `toolPolicy` not showing an approval prompt in Auto mode on devices with their own Claude Code managed settings. They now ask, so unattended scheduled runs stop at them.
* Fixed connectors losing their sign-in when the sign-in server was slow to answer a token renewal or did not answer it. The Connectors page could also stay loading in that case.
* Fixed Cowork tasks and chats showing "Claude Code crashed" when your organization's managed settings for Claude Code, such as a minimum version, stop it from starting. They now show "Claude Code couldn't start" and the reason.
* Fixed new Code sessions starting on the model and effort of the folder's last session when `alwaysStartWithDefaultModel` is on. They now start on the default model and effort.
* Fixed the token limit set with `inferenceMaxTokensPerWindow` not counting the tokens that subagents and conversation compaction use. People now reach the limit sooner, most of all in tasks that use subagents.

**v4.23118.1**

2026-11-09

Bundled Claude Code version: 2.1.321.

**General**

* Changed how Claude Code finds the programs it starts itself on Windows, such as git: it no longer finds them through network (UNC) or relative PATH entries, or behind a link to a network share. Where Git is found only that way, sessions use PowerShell instead of Git Bash.
* Changed the certificate that signs Claude Code on macOS to a newer Developer ID certificate of the same Anthropic team (Team ID Q6L2SF6YDW). Rules that match the Team ID are unaffected; rules that pin the certificate itself need the new certificate added beside the old one.
* Fixed replies stopping with "API Error: EPROTO: The TLS handshake failed" when the connection broke partway through a reply. Claude now keeps what arrived and continues.

**Code**

* Changed skills in a subfolder's `.claude/skills` folder to no longer load during a session when Claude Code's sandbox is on. To use them, start the session in that subfolder.
* Fixed Bash commands sometimes running in the wrong folder when Claude sent several at once and an earlier one changed folders.
* Fixed the project's skills, commands and agents that a worktree lacks, such as files git does not track, disappearing from the menu after Claude entered that worktree. While there, the main project folder's copies are listed and run.

**Cowork**

* Fixed a task or chat showing "Claude Code crashed" at the next message when its saved state file was cut short.

**3P**

* Changed `fable` in `inferenceModels` to request the newest Fable model, unless your gateway's `/v1/models` has an ID `fable` or a model tagged Fable. Requests can fail if that model isn't served. To pick one, keep `fable` and add an entry with its exact ID and `anthropicFamilyTier` set to `fable`.
* Changed tool calls made by a plugin's own code (a mod), rather than by Claude, to never show an approval card. They now run where only the user's approval or Auto mode would have stopped them, including connector tools with no `toolPolicy` entry. Such calls to a tool set to `ask` are refused.
* Fixed Cowork's Progress panel not ticking steps that a subagent marked done.

**v4.23118.0**

2026-11-05

Bundled Claude Code version: 2.1.317.

**General**

* Changed the organization setting that blocks other accounts on a computer: once a member has signed in there, the Claude API key and Console sign-in and the computer's own third-party setup are unavailable too while the block lasts.
* Fixed a new chat's saved draft being deleted when only spaces or blank lines were typed before the draft had loaded.
* Fixed connections failing with a certificate error on computers whose company root certificate was renewed with a new key.
* Fixed Enter or Tab in the "/" menu running a command you had not chosen, or sending your half-typed text, when more commands finished loading.
* Fixed losing the saved sign-in when a company proxy or firewall answered its renewal with a block page.
* Fixed permission and question cards and the "Paused" and "Switched to" notices being cut off, with some buttons out of reach or running out of the card, at 400% zoom or in very short or narrow windows, and the "Switched to" notice not closing there.
* Fixed the third-party history import, the Code tab's queued message and task list, and several saved app files not being read on Windows when the user profile lives in an FSLogix profile container.

**Code**

* Added a Minimize button to the Terminal, Browser, and iOS Simulator panes. A minimized pane stays as a small live view in a corner of the chat, or in the session rail when it's shown. You can expand it again or close it, and in a corner you can also move and resize it (not yet in third-party deployments).
* Changed SSH sessions to hold a message that has waited over a day for its host: it stays above the message box until you press Send now.
* Improved reconnecting SSH sessions through a slow proxy command or jump host on Mac and Linux: your message or Retry now waits up to 90 seconds, unless the SSH config sets `ConnectTimeout`.
* Improved SSH sessions on hosts that ask you to sign in at every connection: they can now ride out longer network gaps without a new sign-in.
* Fixed `SSL_CERT_FILE` and `SSL_CERT_DIR` in Claude Code's managed settings being overridden in Code sessions when the same variable is set on the computer.
* Fixed a Windows issue where quitting during a settings save could leave `~/.claude.json` empty.
* Fixed attached files sometimes failing to upload when the network connection changed during the upload.
* Fixed Claude being unable to read the files of plugins turned on in the managed-settings file when allowed workspace folders are set, for organizations with no server-managed settings.
* Fixed HTML previews in SSH and WSL sessions showing empty charts and tables that the page's own scripts draw. Organizations that set `disableBrowserExternalNavigation` in Claude Code's `managed-settings.json` keep scripts off in these previews.
* Fixed SSH sessions failing to start: "Couldn't start the remote server" on hosts whose home folder is on a slow network drive, and Claude Code start failures on Windows hosts that are not set to English, where low memory and similar causes are now retried and shown with their own message.
* Fixed SSH sessions losing background work on the host after your Claude account's sign-in ran out while the app was away.
* Fixed SSH sessions not reconnecting by themselves after the network drops during a sign-in (with a saved password: one more try while you are at the computer, and one about 30 minutes later if nobody is; Mac and Linux) or after a long outage when the host's firewall limits new connections.
* Fixed the app reconnecting over and over, signing in each time, to an SSH host whose shell start-up files print text or change HOME, now saying what to fix at the first refusal, and SSH sign-in questions from an earlier jump host getting lost when a later jump host shares connections.

**Cowork**

* Fixed a comment on a file seeming to send from a read-only task. It is now saved on the file.
* Fixed Cowork deletions left unsent on the few Windows PCs where an October update moved the app's data folder only part way.
* Fixed imported tasks sometimes starting without your organization's allowed domains when the app was slow to start.
* Fixed imported tasks using Memory after your admin or you turned Memory off.
* Fixed new cloud tasks requesting a model that isn't available to you.
* Fixed removing an import from Settings > Import leaving behind a task whose saved record could not be read.
* Fixed the app closing, reopening and setting up Claude's workspace again when the workspace could not download or set up its copy of Claude Code.

**3P**

* Added "Apps gateway admin" to the user menu, where a Claude apps gateway's spend admins set spend limits and pooled budgets, see spend, and export spend by group and the log of spend limit changes. It shows where people use the gateway's own sign-in and `bootstrapUrl` is on the gateway's address.
* Added `claudeCodeProcessWrapperEnabled`: starts Code sessions through the `processWrapper` launcher in Claude Code's managed settings, on the device or the SSH host. The launcher must supply the inference credential. Not used for sessions that run on Windows, in WSL or in Cowork.
* Added `disableDesktopLocalSessions`: turns off Code sessions that run on the device, WSL included, so Code offers only remote environments such as SSH. Set `sshHostAllowlist` too.
* Added `disableWslSessions` (MDM profile only): blocks Code sessions inside WSL. Unset, they stay blocked on managed devices, and only a machine-wide `false` allows them.
* Added `sshConfigs` (beta): SSH connections offered to everyone in Code's environment menu. Every connection is still checked against `sshHostAllowlist`.
* Added a "JSON config (redacted)" export to Setup on managed devices, for importing into the Admin Console. The values of API key, token and header settings are masked. Check URLs, arguments and text fields before sharing it.
* Added a "Your usage limits" card to Settings > Usage that shows your session and weekly usage limits, where you sign in to a gateway in the app and it reports them. Spend limits do not show there.
* Added a confirmation before you add, upload or turn on a plugin that your organization didn't provide.
* Added a dismissible in-app notice, where a device profile sets `forceLoginOrgUUID`, that the saved Claude Console sign-in will stop working after a future update because its organization is not on the list. It shows the organization's ID to add.
* Added memory to scheduled Cowork tasks that are not in a project: when memory is on, they can read what Cowork remembers but do not save new memories.
* Added sign-in for a plugin's own connector in Cowork and Chat. One sign-in serves all your tasks, chats and scheduled tasks.
* (breaking) Removed `organizationPluginsUrl`. Plugins it installed no longer load, even where the key is still set. Offer any you still need through `allowedPluginMarketplaces`.
* Changed `claudeAiImport.enabled`: Import now also brings projects, memory, scheduled tasks, saved skills, uploaded plugins and some preferences from a Claude Desktop export that the user confirms is their own. Memory and preferences apply at once. Tasks, plugins and skills arrive turned off.
* Changed `claudeAiImport.exportEnabled`: an export now also holds attached files, projects and their files, memory, scheduled tasks, saved skills, uploaded plugins, some preferences and local MCP servers. Passwords or API keys in them are included. Sign-ins and the servers' variable values are not.
* Changed `disableNonessentialServices` to also stop the Code tab from reading the status of GitLab merge requests and Gerrit changes. GitHub is not affected.
* Changed Chat and Cowork on macOS and Linux to ignore cross-certificates between old and renewed private root CAs. If a gateway's or proxy's issuing CA names one by serial number, requests can fail with a certificate error. Put both roots and that CA in the certificate store, then restart Claude.
* Changed Cowork and Chat so the line that shows what Claude is doing reads "Needs your input" while a task waits for you, and "Nothing new from Claude for 2 minutes", counting up, once Claude has sent nothing for two minutes while no tool is running.
* Changed Cowork and Chat to stay at your sent message while a long reply appears. To follow the reply, scroll to the end or press the round button above the message box.
* Changed downloaded updates on macOS and Windows to install sooner: Claude restarts by itself after ten minutes with no Claude window in use and no task running. `disableAutoUpdates` stops new downloads, but an update that is already downloaded still installs.
* Changed HTML previews in SSH and WSL sessions to run the page's inline scripts. To keep them off, set `disableBrowserExternalNavigation` in Claude Code's managed settings (it also limits the Browser pane to localhost). In a new file, add `parentSettingsBehavior: "merge"` to keep Desktop's policy.
* Changed local Code sessions on macOS and Linux: where an organization's configuration sets `allowedWorkspaceFolders`, or leaves `coworkEgressAllowedHosts` unset or without `*`, Claude can still read Terminal panel tabs but no longer opens or types in them. Your own use of the panel is unchanged.
* Changed profiles exported from Setup with Deployment mode set to Third-party only to also set `disableDeploymentModeChooser`, so that earlier versions hide Claude.ai sign-in too.
* Fixed `/etc/claude-desktop/managed-settings.json` on Linux refusing the unredacted JSON config that Setup's Export menu writes. Earlier versions still refuse it.
* Fixed live artifacts that failed on a connector tool nobody had approved, with nothing to click. The artifact now asks the person to allow the tool.
* Fixed Settings > Import & export asking for an app update, with no way to sign in or choose a file, on computers with an older Claude Code. Import now downloads the Claude Code it needs.
* Fixed the built-in GitHub connector's tools failing behind a proxy. They now follow `egressProxyPacUrl`, `egressProxyUrl` or the system proxy. For a ghe.com tenant, also allow `api.<tenant>.ghe.com`.
* Fixed uploaded plugins working only in the tab they were uploaded from, or missing on MSIX installs below Windows 11 and where the app's data folder is reached through a link. Upload earlier ones again, choosing Replace if asked, to use them in every tab.
* Fixed what you see at a Claude apps gateway's spend limit or group budget: the Code tab shows the gateway's own message instead of rate-limit errors, notices no longer offer a plan upgrade, and the "Billing issue" banner is hidden while those notices show.

**v4.16336.0**

2026-11-03

Bundled Claude Code version: 2.1.317.

**General**

* Changed sessions to ignore cross-certificates between old and renewed private root CAs in the certificate store. If a proxy's or gateway's issuing CA names one by serial number (Authority Key Identifier), requests can fail with `UNABLE_TO_GET_ISSUER_CERT_LOCALLY`. Add that issuing CA to the store.
* Deprecated fast mode for Claude Opus 4.8 as of October 30, 2026; it will be removed on November 30, 2026, after which fast mode requests on Opus 4.8 return an error and do not fall back to standard Opus 4.8.
* Removed claude.ai from the sites the built-in browser can import cookies for from another browser. If you imported claude.ai before, you are signed out of it in the built-in browser at the next launch.
* Removed the tools that let Claude list and start shortcuts saved in the Claude in Chrome extension.
* Fixed Claude on Windows staying open with no window after Windows declines an update.
* Fixed dictated words being lost: Quick Entry dictation on Mac could close without adding what you said, and words still arriving in one message box could be discarded when a message was sent from another box on the same page.
* Fixed files chosen in the message box being added after the signed-in account changed.
* Fixed scheduled tasks failing silently: Claude now notifies you when a run couldn't use a connector that needs reconnecting, and when a run can't start.
* Fixed the app coming back hidden or behind other apps, or the Dock icon on macOS showing no window, when the app was opened again (from its Dock icon, a link, a file, or a tray or menu bar item) while it was restarting to install an update or restarting on its own.
* Fixed the Windows installer closing Claude and then failing on computers where an organization's policy blocks apps from outside the Microsoft Store, and leaving Claude closed when an installation fails after it has closed the running app.

**Code**

* Changed worktree sessions: Claude Desktop no longer runs git's `post-checkout` hook when it makes a worktree; Claude Code's own worktrees run none either. `pre-commit` and other hooks still run for commits there. To copy ignored files like `.env` into new worktrees, list them in `.worktreeinclude`.
* Removed the Windows fallback that read Claude Code's `managed-settings.json` from `C:\ProgramData\ClaudeCode`. Keep the file in `C:\Program Files\ClaudeCode`, the only folder that Claude Code itself reads.
* Fixed "Trust new key" failing for SSH hosts on Windows virtual desktops that use FSLogix or similar profile containers.
* Fixed `desktopSessionCleanupPeriodDays` (in Claude Code's settings) not deleting old transcripts of sessions still in the sidebar. Claude Code's cleanup now deletes them at the age its settings give, and they can't be restored.
* Fixed a missing warning in SSH sessions when a sandbox that an organization's managed settings turn on can't start on the remote machine.
* Fixed messages to SSH sessions being lost or stuck with no notice when the connection dropped or Claude Code couldn't start on the host, after the host was rebuilt, or after signing in on the New session page when the first try couldn't connect; they now send, retry, or return to the message box.
* Fixed project and local MCP servers disconnecting after the first turn in some sessions.
* Fixed SSH reconnects on Windows setting off a jump host's phone push at every retry with nobody at the computer.
* Fixed SSH sessions left running overnight stopping with a sign-in error, after Remote Control was denied for the account or after an unrelated crash whose message mentioned "401" or "unauthorized".
* Fixed the previous account's sessions showing in the list after an account change that keeps the page open.

**Cowork**

* Changed HTML and SVG file previews: alert, confirm and print dialogs are removed, including from buttons you click in the page; a page can start a download only shortly after you click in it; and a hung preview no longer stays on screen under the next file's name or keeps running after it closes.
* Changed Reset App Data to also delete the signed-in account's Cowork tasks from Anthropic servers before it resets, where its confirmation dialog says so. Help > Troubleshooting > Delete Cowork VM Sessions and Restart is now named Delete Cowork Data and Restart.
* Fixed a case where resetting memory could clear another signed-in account's local Cowork memories if the account changed during the reset.
* Fixed buttons such as Deny being cut off or out of view on the web fetch, scheduled task, computer use and workflow permission cards in a small or zoomed window.
* Fixed files added while creating a project from an existing folder emptying or replacing a file already in that folder.
* Fixed some links in Claude's replies to files on a Windows computer not opening.
* Fixed the app reinstalling the Cowork workspace (and, on a stop, quitting and relaunching) when the workspace was stopped or Claude was quit while it was still starting, for example by signing out or choosing Help > Troubleshooting > Delete Cowork Data and Restart.
* Fixed the notice shown when a network blocks, interrupts, or alters the download of Claude's workspace, which advised a restart or a reinstall and could not be closed. It now offers Retry, says what to ask an IT administrator to allow, and can be closed where tasks go on without the workspace.
* Fixed workspace notices such as "Additional setup needed" covering a permission request or the message box in a short or zoomed-in window, which hid the request and could make Deny and Allow once unclickable.

**3P**

* Added `deploymentMode` (not read from a bootstrap server): the app runs only on your third-party setup (`3p`), only signed in to Claude.ai (`1p`), or as each person chooses (`any`). `3p` needs your provider or `bootstrapUrl` in the same profile, or Claude.ai's sign-in opens. Older versions read only `disableDeploymentModeChooser`, which Setup no longer offers: for `3p`, set it to `true` too.
* Added `inferenceGatewayAutoModeServerChecks`, a temporary setting, off unless you turn it on, that has the provider behind your gateway check risky Auto mode actions by sending it session details such as folder paths and a user name.
* Added `platformOverrides` to `sessionStatusLine`, to run a different status line program on Windows, macOS or Linux. An older version rejects the whole setting when this is present and shows no status line, so add it only after all devices are updated.
* Added a warning to the app's log and diagnostic report when a Claude Console sign-in's organization is missing from a device profile's `forceLoginOrgUUID` list. A coming release will allow only listed organizations, so add your Console organization's ID to the list now.
* Added the Monitor tool to Code sessions where Bash is available: each new batch of a watched command's output starts a turn, with nobody typing. Turn it off with `Monitor` in `disabledBuiltinTools`.
* (breaking) Changed an unset `desktopHome` to read as `standard` at launches after 12:00 PM PT on November 10, 2026, even where `chatSessionRetentionDays` is set. New conversations that are Cowork tasks are deleted by `coworkSessionRetentionDays`, not `chatSessionRetentionDays`, so set both.
* (breaking) Changed SSH on Windows to reach hosts new to the device (every host, on PCs that keep no app data) through Microsoft OpenSSH 9.4 or newer, not the built-in library. To stay on the library, set `sshTransport` to `builtin` everywhere you manage settings. Mac and Linux then use it too.
* Changed `inferenceModelPricingEnabled`: when on, each session's estimated cost now shows above the message box in Cowork, Chat and Code, not only on the Usage page. Where `sessionStatusLine` is set, its program's line shows there instead.
* Changed a `PreToolUse` or `PermissionRequest` hook whose command is only a quoted path or string, with no `shell`, `args` or `"onFailure": "continue"`, to block calls on PCs without Git for Windows. Install Git and reopen Claude, or for an `.exe` unquote it, add `"args": []`, `"onFailure": "block"`.
* Changed a setting left past its deprecation date, such as `organizationPluginsUrl`, to be ignored, not an error. A device profile holding only such settings no longer locks local settings or sets aside the Admin Console's configuration, whose retention periods then delete idle sessions for good.
* Changed Code sessions on Linux hosts where AppArmor stops the sandbox, such as Ubuntu 24.04 over SSH: shell commands that failed now run unsandboxed, so `coworkEgressAllowedHosts` and `allowedWorkspaceFolders` don't limit them. An AppArmor profile for bubblewrap on the host restores it.
* Changed how `autoMode` lists in Claude Code's `managed-settings.json` apply in local Code sessions and Cowork tasks: an `allow` list without `"$defaults"` replaces the built-in exceptions, and a `soft_deny` or `environment` list without it adds to the built-in rules. Auto mode may ask or block more.
* Changed recurring scheduled tasks to retry for up to about three and a half hours, up from about one, when the inference provider can't be reached. Claude notifies you of the first failure and the final outcome, and when tasks are waiting for you to sign in again.
* Changed SSH from Windows over OpenSSH: each connection signs in at least twice and keeps the sign-ins open, so a per-user login limit must leave room and a one-time code or push is asked at each. The sign-in dialog offers Remember password, and the SSH sessions docs page says how to turn it off.
* Changed the Code tab on devices whose only configuration is a local file, even one copied by a script: with `coworkEgressAllowedHosts` unset and `blockReadsOutsideWorkingDirectories` off, shell commands can reach the network. An empty list still blocks them where Claude Code's sandbox runs.
* Changed which program opens SSH connections from Windows over OpenSSH, now the default: `ssh.exe`, not `Claude.exe`. Where a firewall or endpoint rule allows SSH by program, allow `ssh.exe` too. If it starts but can't reach the network, the connection fails and the built-in library does not step in.
* Deprecated `coworkTabEnabled`, `chatTabEnabled` and `chatAdvancedFileAnalysisEnabled`: `desktopHome` replaces them, and the app stops reading them at 12:00 PM PT on December 17, 2026. Where they keep both Chat and Cowork off, removing them turns both on unless `desktopHome` is `off`.
* Deprecated `sessionRetentionHold` (Suspend session deletion): ignored from 12:00 PM PT on December 17, 2026, when retention periods permanently delete idle sessions it kept. To keep them, first set all three periods to 3650 days where they are set, and in each per-group policy that sets one of them. Once devices have the new periods, remove the key.
* Removed the Chat and Cowork switch from a project's page under Unified Claude. A message sent there now starts a Cowork task, or a chat on a computer that can't run Cowork.
* Removed the Send to Anthropic button from the diagnostic report. To share a report, export it to a file from Help > Troubleshooting > Generate Diagnostic Report.
* Updated the app to the new Claude look: new colors, icons and type. In Cowork and Chat, Claude's steps and progress notes now sit behind one status row, which opens with a click.
* Fixed a "Get set up for agent mode" download prompt appearing in chats and tasks.
* Fixed cases where remote connectors asked people to sign in again: after a brief server or network error while their sign-in renewed in the background, after their organization plugin's folder was briefly missing, or when they signed in just as the connector reconnected by itself.
* Fixed certificate settings such as `NODE_EXTRA_CA_CERTS` in the `env` of Claude Code's `managed-settings.json` not taking effect in some sessions, such as Chat and Cowork. Settings already in that file now take effect, so review them before rolling out.
* Fixed Claude Desktop opening on Code, or showing "Code has been disabled by your organization’s administrator.", at launch when the Admin Console or a configuration server turns Chat on and Cowork off.
* Fixed local and WSL Code sessions that stopped when the app quit or restarted for an update. When you return to one within a day, the app sends one automatic message, shown as yours, asking Claude to continue. That turn uses tokens on your organization's provider.
* Fixed skills that could not be renamed or edited on some Windows virtual desktops with redirected user profiles.
* Fixed the app window and the Setup window growing larger than the screen on small displays or with Windows Text size or Display scale set high, which left the window buttons, the message box and Apply Changes out of reach.

**v4.4212.0**

2026-10-29

Bundled Claude Code version: 2.1.309.

**General**

* Added a per-site "Local network access" setting to the built-in browser's menu, with a question the first time a site tries, for sign-in pages that check a desktop agent such as Okta Verify and for sites that talk to devices on your network.
* Added Cowork's notes to the import from Claude (third-party): where device management turned it on and no HIPAA restriction applies, Settings > Import shows the notes Cowork kept there and can add them to your Claude memory, where memory import is available.
* Added Send to options for partner apps, such as Canva, in the Share menu when a Claude Doc is open on its own page.
* Changed `disableBrowserExternalNavigation` and `browserExternalPageTools` in a device's Claude Code managed settings (`managed-settings.json`, or its MDM or HKLM policy) to apply even when the claude.ai admin console also has managed settings.
* Removed opening the application menu by pressing Alt on its own on GNOME, so that switching keyboard layouts with Alt+Shift no longer opens it. F10 still opens the menu.
* Fixed a reply with two or more cards, such as weather or message drafts, showing only one of them, or showing a card with the wrong pictures or places.
* Fixed background computer use treating a window that had been closed as still open on another desktop, which made Claude click into nothing or ask for full-screen control.
* Fixed the message box sometimes opening without its saved draft, and not keeping what you typed as a draft, when two windows loaded at the same time, for example right after signing in.
* Fixed the side panel opening on its own over the conversation in a narrow window when a reply created an artifact or shared a file, which hid the reply and the message box, including from screen readers.

**Code**

* Changed `remoteControlAtStartup: false` in a device's Claude Code managed settings (`managed-settings.json`, or its MDM or HKLM policy) to apply even when the claude.ai admin console also has managed settings.
* Changed SSH connections through a proxy command or jump host on Mac and Linux, where your SSH config sets no ConnectTimeout, to get a longer second try so a slow route has time to come up; the sign-in dialog for a jump host (ProxyJump) no longer closes after 30 seconds.
* Fixed a message to a new or just-cleared SSH session being refused while the host was unreachable: it now waits and is sent when the host is back, and messages waiting for an unreachable host no longer send by themselves before your organization's settings have loaded.
* Fixed Rewind on the first message shown in a very large session clearing the whole conversation.
* Fixed sessions on an SSH machine losing their connection when an `sshHostCommands` command makes a new one; "Replace …'s host" is now "Create another …", available a minute after the last machine is made.
* Fixed SSH set-up failing at once when Anthropic's download server is busy, and sessions showing only "Reconnecting" when Claude Code couldn't be set up on the host: the app now tries again, names the cause, and offers Retry now.
* Fixed the first message after an SSH session starts or reconnects sometimes silently running without your MCP servers.

**Cowork**

* Fixed a generic error banner sometimes appearing beside the Paused card after safeguards flagged a message.
* Fixed a stopped tool call showing a message written for Claude as a failure.
* Fixed Cmd+Shift+S and Cmd+Shift+B answering on their QWERTY keys under Dvorak and other remapped keyboard layouts.
* Fixed dismissed notices under a reply, such as crisis support or election information, coming back after leaving a chat and returning to it.
* Fixed furigana (readings above Japanese text) in replies showing as raw HTML tags, and Find counting the hidden tag text and missing words under two readings.
* Fixed Return in a background Mac app's text field adding a line break to the field instead of submitting it.

**3P**

* Added `projectsEnabled`. Set it to `false` to hide projects in Chat and Cowork. Projects are not deleted, and they come back when the setting is turned on again.
* Added `sessionStatusLine` to show one line of text above the message box in Cowork, Chat and Code, printed by a program that the app runs. On macOS and Linux the program and every folder above it must be writable only by root, and on Windows it must be in Program Files on the system drive.
* Added `skillScanningEnabled` (beta): run a security scan on each skill a user creates or uploads before it can be used. Skills that fail the security scan are blocked.
* Added a per-site "Local network access" setting to the built-in browser (`builtinBrowserEnabled`). When an https site first tries to reach an app on this computer or a device on your network, the user is asked whether to allow it. `builtinBrowserBlockedDomains` can block devices, not local apps.
* Added Escape to close a side pane of a chat or Cowork task, such as a file or connector pane, when focus is in the pane, and return focus to what opened it. While Claude is replying, Escape in a pane closes the pane, and a second Escape stops the reply.
* (breaking) Changed an unset `desktopHome` to read as `standard` at launches after 12:00 PM PT on November 10, 2026: Unified Claude opens with Cowork on, even where `coworkTabEnabled` is `false`.
* Changed `sshClientPath` (beta) on Windows to accept a path starting with `%LOCALAPPDATA%\` when machine-wide policy (HKLM) sets it, with `sshTransport: system-openssh`, and Claude does not run as administrator. Whoever replaces a program there can see SSH passwords and get around `sshHostAllowlist`.
* Changed Code sessions to ask for approval before starting a dev server from `launch.json` in Auto and Bypass permissions modes, where Claude Code's sandbox (the default on macOS, Linux and WSL) or deny or ask rules in managed settings limit shell commands.
* Changed Cowork to show "Billing issue", with no Try again button, in place of "Something went wrong" when your inference provider or gateway refuses a request with HTTP 402.
* Changed provider API keys saved in Setup to be encrypted where the computer has secure storage. Keys saved earlier are encrypted at the next launch. Versions below 4.29 cannot read them, so after a rollback below 4.29, or a move of the app's data to another computer or account, enter the key again.
* Fixed Settings > Usage and the token limit set with `inferenceMaxTokensPerWindow` leaving out requests that the app makes itself, such as naming a session. These now count toward the limit, and once it is reached the app stops making them, except its connection check.
* Fixed the connection banner's Details and "Copy report for IT" not mentioning managed settings that were not fully applied. Each one is now listed as a warning, and when the connection works, apps configured from a local file also show the "Configuration may need attention" banner.

**v4.29.0**

2026-10-27

Bundled Claude Code version: 2.1.309.

**General**

* Fixed a new chat whose first reply was stopped early refusing every later message with “That chat is no longer available.”
* Fixed deleting a folder on Windows sometimes also deleting files outside it, through a junction or a mounted volume inside it.
* Fixed session starts waiting a minute each, until the app restarted, for a local MCP server whose launch hangs.
* Fixed the automatic local cleanup, in organizations with the Claude Code + Cowork HIPAA configuration, deleting work on an out-of-date retention period after an admin changed it, or on the member’s own or the default period when the admin’s value was invalid.
* Fixed the window sometimes staying blank until you quit the app after a page stopped responding, and the app reloading its window after a long freeze even though the page had started responding again.
* Fixed words in a new chat’s message box being lost when the app returned to New chat because the first message failed to send or the chat turned out not to exist, and a too-long message being lost when its Retry was refused while a newer draft was in the message box.

**Code**

* Changed which `CLAUDE_*`, `ANTHROPIC_*` and `DISABLE_*` variables SSH and WSL sessions take from your computer’s environment: most settings, on/off values and numbers still go; most other text, such as a cloud provider’s key or base URL, goes only if saved under Environment variables.
* Fixed archiving an SSH or WSL session removing its worktree with uncommitted changes after a cancelled start.
* Fixed environments saved from another window or device disappearing when a window that had been open for a while saved its own list.
* Fixed messages being lost: queued messages in a local session when Claude Code crashed or stopped responding mid-turn, which now stay queued until you send them, and an unsent message to an SSH or WSL session when you pressed Esc with text in the message box.
* Fixed SSH sessions failing to connect or start when a background job from the host’s start-up file prints text after login or the host’s SSH config sets `SessionType`, when the connection dropped as a session started, and on some hosts with a false “shell start-up files” error.
* Fixed the app resending an SSH password after the server had refused it and disconnected, which could lock the account.

**Cowork**

* Changed deleting a task or a Dispatch chat so that, when the deletion can’t be completed, it is kept with an error and you can try again. Deleting a Dispatch chat also removes earlier copies of it on this computer.
* Changed Skip all approvals to follow your organization’s Cowork setting instead of its Claude Code settings. A device’s own Claude Code managed settings still apply. When an admin turns it or Auto off, tasks in that mode drop lower at their next start or message. Not in third-party deployments.
* Changed web fetch in scheduled tasks, outside Auto and Skip all approvals modes, to need a URL named in the task’s instructions or found by search or an earlier fetch. Not in third-party deployments.
* Fixed a task that could stay stuck on “working” after a follow-up message’s attachment failed to upload, or after you pressed Stop while an attachment was still uploading.
* Fixed computer use working in the background on Mac replacing all the text in a field when the app was slow to respond, leaving a field you were typing in selected so one key press wiped it, sending clicks aimed outside a window to its edge, and getting stuck at Finder’s Go to Folder.
* Fixed shell commands continuing to run, or starting, after you pressed Stop.

**3P**

* Added `behavesAs` to `inferenceModels` entries. It names the Claude model behind a gateway alias or other Model ID that Claude Desktop can’t identify, so the ID gets that model’s effort levels and limits. Once any entry sets it, sessions ignore `modelPicker` in people’s own Claude Code settings.
* Added `defaultState` to remote `managedMcpServers` entries. Set it to `off` to provide a connector that stays out of each person’s sessions until they turn it on under Connectors in the + menu. Adding `off` to a connector in use turns it off for everyone who has not switched it on.
* Added `oauth.omitResource` to remote `managedMcpServers` entries, for an identity provider that rejects the OAuth `resource` parameter, as Microsoft Entra ID can (AADSTS9010010). It needs `oauth.clientId`, an API `oauth.scope` and exactly one sign-in server, or the server is not loaded.
* Added `platformOverrides` to local, remote and web search `managedMcpServers` entries, so that one configuration can give a server a different command, arguments, environment or helper on Windows, macOS and Linux. An invalid value under any one of them drops the server on every device.
* Added `toolTimeoutSec` to local and remote `managedMcpServers` entries. It sets how many seconds, 5 to 3,600, a tool call to that one server may run, in place of `mcpToolTimeoutSec` for that server.
* Added a warning in Cowork, Chat and Code once a person has used 75% of the token limit set with `inferenceMaxTokensPerWindow` and `inferenceTokenWindowHours`. Set `inferenceTokenWarningPercent` (1 to 100) to change the percent. At the limit it reads “Token limit reached” and cannot be closed.
* Changed `managedMcpServers` entries with `server: "github"` so that `pull_request_review_write` asks before every call, comment-only reviews and thread resolves included, even when `toolPolicy` allows it. Where no prompt can be shown, the call is refused. `toolPolicy` can still block it.
* Changed a failed `PreToolUse` or `PermissionRequest` hook with `"shell": "powershell"` to block the call on PCs without Git for Windows unless it sets `args` or `"onFailure": "continue"`. If written for Bash: remove `shell`, add `"onFailure": "block"` to keep blocking, install Git, reopen Claude.
* Changed an unset `desktopHome` to open Unified Claude at launches after 12:00 PM PT on November 10, 2026. With Cowork on, a set `chatSessionRetentionDays` without an equal `coworkSessionRetentionDays` keeps the current view.
* Changed `chatTabEnabled` and `chatAdvancedFileAnalysisEnabled` to have no effect where an unset `desktopHome` with Cowork on starts to open Unified Claude (November 10, 2026).
* Changed Chat, Cowork and Code sessions to no longer start while Claude’s provider connection settings are missing, invalid or not yet fetched from your organization’s server. Claude says so at once.
* Changed the Microsoft 365 connector to keep each saved sign-in per `tenantId`, `clientId`, `azureCloud` and `continuousAccessEvaluation`. Connected users sign in again once after this update. Where `microsoftAuthDefaultAccount` is `enabled` on Windows, they get the account picker from then on.
* Improved the “Configuration sync issue” banner for a fetched configuration with no connection settings that Claude can use. It now says to contact your administrator and adds “Copy report for IT”.
* Updated the built-in GitHub connector to github-mcp-server v2.0.2. New tools that make changes ask before every call by default: `update_issue_comment` and, in toolsets that are off by default, `create_repository_ruleset`, `custom_properties_write` and `assign_copilot_to_issue_with_intent`.
* Fixed Cowork and Chat saying that a connector your organization set up needs authorization or failed to connect, when Claude Code’s own configuration on the device, such as `managed-mcp.json`, lists a server of the same name. Cowork and Chat now leave out the device’s server of that name.
* Fixed Cowork and Chat showing an error when Claude Code’s process was ended from outside the app while idle after a response had finished. On macOS that error blamed security software.
* Fixed memory being impossible to pause when Cowork is turned off. Memory’s settings are now in Settings > General.
* Fixed the Setup window leaving a typed value out of the saved or exported configuration: a host typed in “Allowed egress hosts” or “SSH host allowlist” before pressing Tab, or a tool picked under “Disabled built-in tools” without Add. Saving is now blocked while a JSON field holds invalid text.

**v3.6556.2**

2026-10-22

Bundled Claude Code version: 2.1.308.

**General**

* No user-facing changes.

**Code**

* No user-facing changes.

**Cowork**

* No user-facing changes.

**3P**

* No user-facing changes.

**v3.6556.1**

2026-10-22

Bundled Claude Code version: 2.1.308.

**General**

* Changed read-only `allowedWorkspaceFolders` entries with an unset or unsupported `%VAR%` (any on SSH hosts): the folder holding it turns read-only (`~/Work` for `~/Work/%X%/a`), or every allowed folder if it starts the entry. Another system’s variable (`%APPDATA%` on macOS or SSH) is still ignored.
* Fixed chats from an interrupted bulk delete coming back with no notice; the next launch now lists them.
* Fixed dictation problems: keyboard focus being lost or jumping behind an open dialog when a recording starts or ends, a click or Enter meant to finish a dictation sending your message when the recording had just failed, and an empty recording moving the cursor to the start of your draft.
* Fixed editing a new chat’s first message while it was still sending, which sent the edit to a chat that did not exist and lost it. Edit now appears once Claude starts to reply.
* Fixed renaming an open artifact from its title menu reloading it and clearing anything you had typed or selected in it.
* Fixed Reset App Data on Windows sometimes deleting files outside Claude’s data folder.

**Code**

* Added SSH connections in the macOS and Linux apps that get their host from your own command: add an entry with an `id`, `name` and `command` under `sshHostCommands` in your Claude Code settings, then choose "Create" with its name in the environment menu. Not in third-party deployments.
* Added the ability for Claude to press keys such as Return, Delete and the arrows, rotate the simulator, and show or hide the on-screen keyboard in the iOS Simulator.
* Changed `allowedWorkspaceFolders` on SSH hosts: an entry is left out, and allows nothing, unless it is a full path for that host (`~/work`, not `work`; on Windows `C:\work`, not `\work`) with no `..`. A symbolic link listed inside another listed folder is left out too: list the folder it points to.
* Changed a folder’s permission mode to be saved separately for this computer, each SSH host, and each WSL distribution. Folders set to Bypass permissions start in their default mode until you pick it again and confirm; on SSH and WSL, earlier picks more permissive than their default no longer apply.
* Fixed deleting a session right after opening it, which left its transcript on this computer.
* Fixed SSH sessions being ended or auto-archived while their task was still running, messages sent during a connection loss never being delivered, sessions opening with only part of their history, and refused sign-ins being retried in the background, which could count toward the host’s lock-out.
* Fixed the cloud environment editor losing, changing or reordering environment variables, and adding backslashes, when a value mixes quotes and backslashes or contains both kinds of quote.

**Cowork**

* Changed MCP tools that their server marks as needing a person to ask only on the in-app card, so their notifications have no Allow button and scheduled tasks go on without those calls.
* Removed `/schedule` from the slash menu; typing it now fills in a request to schedule the task, like the Schedule button.
* Fixed Claude not finding your plugins and skills in scheduled tasks and other tasks not open on screen, except in third-party deployments.
* Fixed earlier tasks missing from the list on some Windows computers where an older version of the app had started blank and signed out. They come back the next time the app starts.
* Fixed screen readers saying only “Claude wants to use:” when focus moves to a request to use your computer, without naming the apps or access it asks for.
* Fixed the notice for a failed workspace start sometimes not appearing, and tasks started from a plugin’s setup card, a connector’s suggested prompts or an onboarding suggestion being silently dropped after Claude’s workspace failed to start.

**3P**

* Added `headersHelperArgs` and `envHelperArgs` to `managedMcpServers` entries: arguments for the entry’s `headersHelper` or `envHelper`, so one helper script can serve several servers.
* Added `installedUpdateEnforcementEnabled` and `installedUpdateEnforcementHours`. With `disableAutoUpdates` and the first `true`, Claude restarts into a version installed while open after the second’s hours (1 to 72; unset: 72, then once idle). On Windows (MSIX) it may stay closed until reopened.
* Added `quickEntryScreenshotsEnabled` and `quickEntryFileSharingEnabled` on macOS. Set to `false`, they turn off screenshots (and the Screen Recording request) and attaching the file open in another app (and the Accessibility request), in Quick Entry and in @-mentions of an app’s window.
* Added a “Relaunch to update” notice on macOS, Linux and Windows (MSIX installs) when a newer version is installed while the app is open on a device with `disableAutoUpdates` set.
* Added cached token counts, read and written, to each tab on Settings > Usage, so that the tokens behind the estimated cost can be seen.
* Added Storage to Settings > This computer > System: it shows the disk space Claude uses, lets you free up space by deleting inactive chats and Cowork tasks and cleaning up inactive Code sessions, and opens from the new low-disk-space warning or with `/storage` in Chat, Cowork and Code.
* Changed `sshClientPath` (beta) on Windows to accept Git for Windows’ `ssh.exe` or another OpenSSH 8.5 or newer under Program Files. Device management, or the bootstrap server it names, must set the key and also set `sshTransport` to `system-openssh`.
* Changed the approval prompt for `managedMcpServers` from a bootstrap server: for a remote connector with a helper script, it now shows where the helper’s output is sent and asks again when that address changes. People who approved such a connector are asked once more after updating.
* Changed the built-in GitHub connector to ask before every call of `issue_write`, `sub_issue_write`, `pull_request_review_write`, `add_reply_to_pull_request_comment` and five write tools that `toolsets` can enable. An exact `toolPolicy` key, or `"*"`, can still allow them.
* Changed the built-in GitHub connector’s `actions_run_trigger` tool to ask before every call whatever `toolPolicy` says. `toolPolicy` can still block it.
* Changed the built-in Microsoft 365 connector’s tool for reading files, messages and folders to ask for approval once more in Chat and Cowork after this update, where “Always allow” had been chosen.
* Changed the Setup window’s firewall allowlist to list `hcaptcha.com` and `*.hcaptcha.com` for sign-ins on Anthropic’s pages (Claude Console, admin console, Claude.ai import) and the hosts of MCP servers and plugin marketplaces that a bootstrap server or the admin console delivers. Export it again.
* Changed update checks to use `releases.claude.com` when `bootstrapUrl` is on `config.claude.com` and `bootstrapEnabled` is not off, even with `updateViaUpdatesHost` off.
* Improved how quickly Cowork lists recent tasks and chats at launch when many sessions are saved: recent ones appear first, with a placeholder row at the end of the list while older ones load.
* Fixed Cowork and Code showing empty session, project and scheduled-task lists when the app starts while the bootstrap server is unreachable, on devices that fetched their configuration before and whose profile sets no `inferenceProvider`. Scheduled tasks now wait until the connection is restored.
* Fixed Cowork’s live list of steps and progress notes showing only when a reply began with steps. It now follows whichever steps Claude is working on, also after text or an answered question.
* Fixed gateway sessions quietly running a newer Opus when Opus 4 or 4.1 was picked. The picked model is now requested. If your gateway, or the provider behind it, no longer serves it, sessions and scheduled tasks on it now fail: remove it from your model list and move those tasks to another model.
* Fixed plugins being uninstalled when an admin moves an `allowedPluginMarketplaces` entry to a new source: in the same change, set the new entry’s `expectedName` to the old marketplace’s name. Plugins that the marketplace takes from another repository are still uninstalled.
* Fixed plugins installed from a marketplace folder on this computer having no Settings tab on their page in Customize, so Code tab sessions ran them without the values they ask for. Values entered earlier in a terminal must be entered again in that tab.
* Fixed Quick Entry not starting anything; a Quick Entry prompt now starts a session.

**v3.1623.4**

2026-10-22

Bundled Claude Code version: 2.1.308.

**General**

* Changed plugins that the app loads to ask before using the tools they pre-approve when your organization's Claude Code managed settings, such as `managed-settings.json`, set `allowManagedPermissionRulesOnly`.

**Code**

* Fixed GitHub's MCP server write tools showing a form that closed without creating anything.

**Cowork**

* No user-facing changes.

**3P**

* Changed which servers in Claude Code's `managed-mcp.json` are stopped by `isLocalDevMcpEnabled` set to `false` or by `allowedPluginMcpServers`: a local MCP server that uses `${VAR}` only in its `env` values now runs. One with a variable in its command or arguments is still stopped.
* Fixed every request failing when a gateway or cloud provider rejects tool search; the request is now sent again without it.

**v3.1623.1**

2026-10-21

Bundled Claude Code version: 2.1.304.

**General**

* No user-facing changes.

**Code**

* No user-facing changes.

**Cowork**

* No user-facing changes.

**3P**

* No user-facing changes.

**v3.1623.0**

2026-10-20

Bundled Claude Code version: 2.1.304.

**General**

* Added Storage to Settings. It shows the disk space Claude uses and lets you free up space by removing inactive Cowork tasks and Code sessions; a low disk space warning opens it, and so does typing `/storage` in Cowork and Code. Not yet available on third-party deployments.
* Changed the minimum Windows version to Windows 10 version 2004 (build 19041). PCs on an older Windows keep the version of Claude they have, and the Microsoft Store version is unchanged.
* Removed the "Open external link" confirmation for most links to other websites. Third-party deployments keep it.
* Fixed messages that had not finished sending being lost after a reload: a failed or still-uploading first message now returns to New chat, an edited message that failed to send reopens in its edit box, and a notice says when a message wasn't sent.
* Fixed pop-out windows (Projects, Code sessions, side panes) closing for good when you sign in again or the app reloads its window; they now reopen.
* Fixed saving a skill failing, and sessions starting without skills, on Windows when the full path of the app's skills folder has 260 characters or more.
* Fixed the app freezing on macOS when Claude asked for permission to use an app and the system did not provide that app's icon.

**Code**

* (breaking) Changed `disableDesktopLocalSessions` in Claude Code's managed settings so that the text "true" turns off local sessions, as the boolean does; earlier versions ignored the text.
* (breaking) Changed `sshHostAllowlist` in claude.ai admin settings and in Claude Code's managed settings to also cover a session's jump hosts: each `ProxyJump` host, and the host in a `ProxyCommand` written `ssh -W %h:%p host`, must be on each list that is set, by its `HostName`.
* (breaking) Changed local sessions where claude.ai admin settings apply: a Claude Code managed-settings file on the computer that fails to load now keeps Code sessions from starting or resuming on that computer until it is fixed.
* (breaking) Changed local sessions where claude.ai admin settings apply: the local-session ban (`disableDesktopLocalSessions`) in the computer's own Claude Code managed settings now applies too, so Code sessions on that computer no longer start or resume; sessions already running continue.
* (breaking) Changed saved SSH passwords where claude.ai admin settings apply: the saved-password ban (`disableSshSavedPasswords`) in the computer's own Claude Code managed settings now applies too; passwords already saved are kept but are not offered or used.
* (breaking) Changed SSH sessions on macOS and Linux hosts to not start when the host can't report the real location of one of the session's folders. The error says to start a new session from paths with no symbolic links.
* (breaking) Changed SSH sessions to stop starting the MCP servers from your desktop settings on a remote host whose administrator uses Claude Code's `managed-mcp.json` to allow only their own servers.
* (breaking) Changed SSH where claude.ai admin settings apply: hosts missing from `sshHostAllowlist` in the computer's own Claude Code managed settings are refused, whatever admin settings allow. An empty or malformed list turns SSH off; with no list there, only the admin settings list applies.
* (breaking) Changed the Browser pane in SSH sessions to keep sign-ins separate for each session and only until you quit the app, to open localhost (your computer) and private-network addresses only when you type them, and to no longer open intranet sites at public-looking names, even when typed.
* (breaking) Changed WSL sessions, and SSH sessions on macOS and Linux hosts, to stop using an added folder whose saved path is relative, starts with `//`, or starts or ends with a space, the next time the session starts. The folder stays listed in the session.
* Removed "Download file" for script files such as .js, .bat and .ps1 shown as text in SSH, WSL, cloud and Remote Control sessions; Copy file contents remains.
* Fixed an app update or restart ending work on an SSH host: sessions in the Windows app now carry on with a task still running on the host instead of starting it afresh, and on macOS and Linux a restart after an update no longer ends a task, or drops a permission prompt, older than three days.
* Fixed messages queued or sent in a local session while Claude was working being lost when the app quit, updated or crashed; they now come back at the next launch, held until you send them.
* Fixed removing an inactive session's worktree, from Settings or through Claude, also deleting an archived session's worktree nested inside it, including uncommitted changes; both are now kept, and a worktree that gains uncommitted changes after a clean preview is kept too.
* Fixed SSH sessions in the macOS and Linux apps failing to connect to servers that allow only one session per connection (`MaxSessions 1`). The app now signs in separately for each connection it opens there, so a server that asks for a one-time code at every sign-in asks more than once.
* Fixed the automatic local cleanup deleting a session's Remote Control conversation on claude.ai, for organizations with the Claude Code + Cowork HIPAA configuration; the conversation is now archived.

**Cowork**

* Added a Hand off to Claude Code option to the menu under a design's name. It opens Claude Code with a prompt to build the design in your codebase, or gives you the prompt to paste.
* Changed the import from Claude (third-party) where device management turned it on: a copied Cowork task or project now keeps an attached home, Documents or `~/Claude` folder. Folders above home and system folders such as `~/Library` or `AppData` are still left out.
* Fixed global instructions sometimes reverting to an earlier version after an older task was archived, deleted, cleaned up or continued.
* Fixed recently opened tasks being removed by the automatic local cleanup after an app restart, for organizations with the Claude Code + Cowork HIPAA configuration.
* Fixed the folder picker sometimes showing "Couldn't load" until the page was reloaded.

**3P**

* Added `quickEntryDefaultShortcut`, which sets the Quick Entry shortcut, or `off` for none, for users who have not chosen their own in Settings.
* Added `releaseChannel`. Set it to `staggered` to have devices update to releases that Anthropic marks after they have fully rolled out on `stable`; those devices skip the releases in between, and fixes reach them later.
* Added an optional `icon` to remote and local `managedMcpServers` entries, a PNG or JPEG image as a base64 `data:` URI of up to 4,096 characters, shown so users can tell connectors apart.
* Added nested sessions to local and SSH sessions in the Code tab: Claude can start a task in a separate session, which appears under the original session in the sidebar and reports back to it. Each nested session sends its own requests to your inference provider.
* Added the new Code tab: the New session page with saved environments (folders and SSH hosts), the session rail, sidebar grouping by environment, and the pickers under the message box. Anthropic-hosted cloud environments, Remote Control, voice input and worktrees for extra folders remain unavailable.
* Added to Code tab sessions Claude's plan and a next-step box at the end of a turn, suggested next actions, `/btw` side chats in a pane, and permission requests, questions and suggested tasks shown in the conversation.
* (breaking) Changed `sshHostAllowlist` (beta) to also cover a session's jump hosts: each `ProxyJump` host, and the host in a `ProxyCommand` written `ssh -W %h:%p host`, must be on the list by its `HostName`. The error on a refused session names the host to add.
* Changed "Sign in with Claude Console" to keep your sign-in instead of creating an API key in your organization. The app keeps using a key created by an earlier version until you next sign in.
* Changed `builtinToolPolicy` to accept every built-in tool name Claude Code publishes, so an entry for a tool such as `CronCreate` or `LSP` is no longer dropped.
* Changed `isLocalDevMcpEnabled`: `false` also stops local MCP servers from plugins (your organization's marketplaces included), from Claude Code's `managed-mcp.json` if they use `${VAR}`, and in Code from Claude Code's own configuration files. Remote and org-plugins directory servers still run.
* Changed subagents in Code tab sessions to run in the background even when Claude asks for the foreground, so they keep running after Stop; Claude can also now start a fork of the conversation as a subagent.
* Changed the restart when a device-management profile that sets more than the app-behavior keys first applies while the app runs on a user's own saved configuration: the dialog appears right away, not after `relaunchEnforcementHours`.
* Fixed "Or sign in with Claude.ai" leaving "Couldn't connect to Claude" at every launch where claude.ai is blocked: a launch with nobody signed in to Claude.ai now returns to the organization's sign-in page. On managed devices the error screen also has a "Sign in with your organization" button.
* Fixed Claude in Cowork being told to save its work in a connected folder under an `allowedWorkspaceFolders` entry whose `mode` is `ro`. Claude is now told which folders are read-only and to save new files and edited copies in a writable connected folder or, if there is none, the outputs folder.
* Fixed importing the same folder or exported zip again from Settings > Import & export creating a second copy of every session. Repeating an import made with an earlier version still copies its sessions once more.
* Fixed the environment variables editor failing to open or save, plugin command permissions being forgotten at every restart, and adding a project's folders again not restoring Chat's access to them, after the app's data folder was moved to another computer or the system keychain was reset.

**v2.42304.2**

2026-10-19

Bundled Claude Code version: 2.1.299.

**General**

* No user-facing changes.

**Code**

* No user-facing changes.

**Cowork**

* No user-facing changes.

**3P**

* No user-facing changes.

**v2.42304.0**

2026-10-15

Bundled Claude Code version: 2.1.299.

**General**

* Changed the certificate that signs the bundled Claude Code helper (`claude.exe`) on Windows to the renewed one that the app and its installer have used since v2.37337.1. Rules that hold the certificate itself, such as a Microsoft Defender certificate indicator, need the new certificate added beside the old one.
* Changed the import from Claude (third-party) where device management turned it on: after the import, Claude now adds local MCP servers and starts those that were on, installs the desktop extensions and uploaded plugins that your organization allows, and, where your organization allows skill creation, uploads skills that grant tools or declare hooks, all without asking you to confirm. Before, each local MCP server waited for you to confirm its command and settings. Organizations under the HIPAA restriction get none of these.
* Improved the import from Claude (third-party): copied scheduled tasks keep their files and folders. Where device management turned it on and no HIPAA restriction applies, Settings > Import offers your instructions for Claude and Cowork, and tasks keep tool approvals for unchanged local MCP servers.
* Fixed Arabic and Hebrew text reading in the wrong order in chat titles, session titles, messages, plans, search results, file views, feedback dialogs and the Code tab.
* Fixed some plugins never installing after being enabled on claude.ai because one of their files is very repetitive, such as a long empty table.
* Fixed some Update buttons planning a restart with nothing on screen while sessions were still running; they now ask first and can be cancelled.
* Fixed the app sometimes starting with no window open, including after restarting from the Help menu on Windows and Linux when the app had started automatically at sign-in.
* Fixed tool approval prompts staying hidden behind a full-screen MCP app after the chat preview was closed.

**Code**

* Added a Context card to the session rail, to the right of the conversation. On plans with usage limits, the ring under the message box now shows plan usage, and context usage is in this card. If the rail is hidden, use the Show session rail button at top right (not yet in third-party deployments).
* Added a session rail to the right of the conversation, with cards including the session's environment, context, connectors, outputs, changes, servers, and background tasks. Right-click a card's header to choose which cards show (not yet in third-party deployments).
* Added environments: save a folder, SSH host, cloud environment, or Remote Control machine, with a worktree and branch setting for each folder, and pick one when you start a session. "Save as environment" at the top of a session saves where it started (not yet in third-party deployments).
* Added nested sessions in local and SSH sessions: Claude can start a task in a separate session, which appears under the original session in the sidebar and reports back to it. In Settings > Claude Code, choose what happens when you ask for an unrelated task (not yet in third-party deployments).
* Added a box at the end of the conversation in local and SSH sessions that shows Claude's plan while it works. When a turn ends, the box can show a short recap with buttons for what to do next (not yet in third-party deployments).
* Added Environment to the sidebar's Group by menu. It groups sessions by their saved local or SSH environment, or by folder or repository when they have none. Custom groups are now called sections (not yet in third-party deployments).
* Changed the New session page: choose where Claude runs and which folder to use in the row under the message box, or pick a recent environment from the card on the page. For a Git folder, Branch and Worktree are at the bottom of the folder menu (not yet in third-party deployments).
* Changed the sidebar's Filter button to Group and sort, which appears when you hover a group heading. Use it to change grouping or sorting, show routines or empty groups, or open View all for archived sessions (not yet in third-party deployments).
* Changed pull request controls to appear in the Changes card on the session rail, instead of in a bar above the message box. Each open pull request's menu has Auto-fix, Merge when ready, and auto-archive options (not yet in third-party deployments).
* Changed the folder and repository menu to appear in the Environment card on the session rail, next to the branch and Remote Control, instead of in the session's title bar (not yet in third-party deployments).
* Changed the row under the message box to hold the permission mode, one menu for model and effort, and the usage ring. The `+` menu and the microphone moved inside the message box (not yet in third-party deployments).
* Changed `/btw` in local sessions to open a side chat in a pane beside the session, with a tab for each side chat (not yet in third-party deployments).
* Changed permission requests and questions to appear in the conversation instead of above the message box. In local and SSH sessions, suggested tasks appear there too (not yet in third-party deployments).
* Changed the Git operations the app runs for you (the commit and stash around a branch switch, the in-folder branch switch, and the push behind "Continue in cloud") to no longer run repository Git hooks; push Git LFS objects from a terminal before continuing in the cloud.
* Removed the "Get started with Claude Code" checklist from the sidebar.
* Fixed "Rewind to here" failing with "Can’t rewind to this message." on any message but the latest in cloud and self-hosted sessions.
* Fixed deleting a session on an SSH host whose helper had not yet updated also deleting a branch holding unpushed commits.
* Fixed SSH sessions silently losing part of Claude's output, getting stuck reconnecting after another session on the same host failed to start, and ending the terminal on Windows computers when the host closed the connection.
* Fixed untracked files in a session's worktrees being deleted when the session was archived after Claude moved it to the cloud.

**Cowork**

* Changed computer use on macOS to no longer save files into hidden or protected folders, such as Homebrew's folders and shell start-up locations, or give a document a hidden or otherwise protected name.
* Changed Settings › Import to no longer offer the third-party app’s local MCP servers for organizations under the HIPAA restriction.
* Fixed computer use typing text twice into a busy web page in a background app.
* Fixed Enter selecting a slash menu item instead of sending the message when a "/" word, such as "/s", came after other words.
* Fixed the conversation sometimes jumping back to the bottom when you scroll up with Page Up, Shift+Space or the Up arrow key while Claude is responding.
* Fixed the workspace sometimes failing to start on Windows with a connection timeout error.

**3P**

* Added support in the macOS and Linux apps for SSH sessions carrying on across an app restart, and automatic recovery on every platform when Claude Code on the host is lost mid-task while the app is running: the app restarts it and continues the task, even with nobody at the computer.
* (breaking) Changed what a failed `PreToolUse` hook does on Windows computers without Git for Windows: if it sets none of `shell`, `args`, or `onFailure`, it now blocks the tool call. Such a hook runs in PowerShell there, where a command written for Bash can fail, so a hook that matches every tool can block every tool call. This includes hooks in plugins and in Claude Code's managed settings (`managed-settings.json` or the Windows policy registry value), such as one that other software adds. Either install Git for Windows in its default location and then quit and reopen Claude, or put the hook's program in `command` and its arguments in `args`. Add `"onFailure": "block"` if a failed hook should still block the call.
* Changed `claudeAiImport.automatic3pImport` to reinstall, without asking, the optional plugins that a user had switched on from any optional `allowedPluginMarketplaces` entry (GitHub, git, or a URL on any host) with the same source in the old and new organization, not only from the gateway or bootstrap origin. This includes computers that moved organizations before this version, at their first launch with it.
* Changed `mcpPersistentAlwaysAllowEnabled` to also apply to Code sessions on the device, in WSL and over SSH: when it is `false`, MCP tool prompts offer "Allow for this session" instead of "Always allow", and scheduled tasks offer no lasting approval unless `mcpScheduledTaskApprovalLifetimeDays` is one day or more.
* Changed Chat's file-analysis sandbox (`chatAdvancedFileAnalysisEnabled`) to reach the hosts in `coworkEgressAllowedHosts`, for example to install packages. As in Cowork, its commands run without an approval prompt. Before, it had no network access by default. With no list, or an empty one, it still has none.
* Changed session export in Settings > Import & export to cover everything by default instead of the last 30 days and to list what the file includes and leaves out; the import of a Claude Desktop export file also starts on everything.
* Fixed a message typed at the token limit being discarded in Cowork and Chat. The message shown at the limit now also says when the limit resets and, in Cowork and Chat, has a View usage button.
* Fixed Code tab SSH sessions on Windows hosts without Git for Windows refusing every shell command with "Enterprise policy requires sandboxing". The refusal stays for organizations that deny or ask on Bash commands by pattern, or whose `disabledBuiltinTools` holds `Bash` (with or without a pattern), `PowerShell` with a pattern, or a name the app does not recognize.
* Fixed connectors losing their saved sign-in when Claude starts while the macOS keychain is locked; the connector now says what to do.

**v2.37337.1**

2026-10-13

Bundled Claude Code version: 2.1.295.

**General**

* Added "Open in new window" for chats, so a conversation can stay open in its own window beside the main window.
* (breaking) Removed the former managed-configuration key names `isDxtEnabled`, `isDxtSignatureRequired`, and `isDxtDirectoryEnabled`. In a profile that still uses one, the name is now an unrecognized key: its setting no longer applies and the deprecation notice no longer appears, so unsigned extensions load and, on standard deployments, extensions are allowed and the extension directory shows. Set `isDesktopExtensionEnabled`, `isDesktopExtensionSignatureRequired`, and `isDesktopExtensionDirectoryEnabled` to the same values. This differs from earlier notes for third-party deployments, which said extensions would be disabled and only signed extensions would load. A macOS profile or Windows user policy that holds only former names is no longer read as managed configuration, so the device becomes unmanaged. A Windows machine policy or Linux managed settings file that holds only former names is reported as a configuration error, and local settings stay disabled.
* Changed the certificate that signs the Windows app and its installer to a renewed one from the same publisher. Rules that allow Claude by publisher are unaffected; rules that pin the certificate itself need the new certificate added beside the old one.
* Fixed a message that failed to send being lost when the page reloaded; it now stays in the chat with its Retry.
* Fixed chats losing access to this computer's files and apps when registering the computer took more than a few seconds.
* Fixed computer use in the background taking your keyboard: a dropdown menu that a click or key opens in a background app is now closed again at once instead of swallowing what you type.
* Fixed MCP servers and preview dev servers launched through npx or npm failing to start on Windows when Node is installed under Program Files or an argument contains a space.
* Fixed new Cowork tasks and Code sessions still connecting through the previous proxy after a proxy auto-config (PAC) file's answer changed, which failed with connection errors until the app was restarted.
* Fixed plugins loading without their skills and tools, scheduled tasks failing to load, folder reads, and "Open with Claude" failing when the Windows profile lives in an FSLogix or similar profile container.

**Code**

* Added Auto save to the Files pane editor, with an option in the pane menu to turn it off.
* Changed SSH on Windows to use only an `ssh.exe` found on `PATH`. A `.bat`, `.cmd` or `.ps1` wrapper named `ssh` is no longer run.
* Fixed Code sessions with hundreds of added folders failing to start on Windows.
* Fixed file edits being skipped in SSH sessions on Mac hosts that use a worktree while the app is closed or the computer is asleep.
* Fixed messages Claude wrote before a tool call disappearing into a collapsed group of tool calls.
* Fixed sessions failing to start when many sessions that each use a worktree of a large repository start at the same time.
* Fixed sessions that hold a very large prompt sometimes showing an error in place of the conversation.
* Fixed sessions with background agents not continuing on their own after the 5-hour usage limit resets.
* Fixed some Claude Code crashes on Windows that cut off a response showing "Session was interrupted" instead of the crash message with Try again.

**Cowork**

* Improved the "workspace disk full" prompt so cleaning up frees enough space to keep working.
* Fixed charts, tables, and diagrams in artifacts staying blank when offline or when the network blocked the site their libraries came from. The libraries now come with the app.
* Fixed Cowork tasks on a computer whose administrator turned off the local VM trying to start on that computer instead of in the cloud.
* Fixed messages that could not be sent sometimes appearing as sent, with no error shown.
* Fixed scheduled tasks on your computer that could not be edited after their first run ("Failed to update scheduled task").
* Fixed the first message of a new task being lost when the app reloaded while the task was starting.

**3P**

* Added `developerModeEnabled`, which lets admins turn off Developer Mode and block installing extensions from a folder. It also applies on standard deployments.
* Added a "Not set" or "Allow none" choice to the empty `coworkEgressAllowedHosts` and `sshHostAllowlist` (beta) lists in the Setup window. "Allow none" saves and exports an empty list.
* Added a configuration warning for a `disabledBuiltinTools` entry spelled with underscores or hyphens, such as `web_fetch`; the warning gives the correct name, `WebFetch`.
* (breaking) Removed the deprecation notices for the spellings that stopped being accepted on October 7, 2026: header maps written as a string or list, `inferenceGatewayAuthScheme: "auto"`, the `ask-session` permission value, older `managedMcpServers` entry forms, and the `orgPluginSettings` record form. Such a value is now reported like any other invalid value; the replacements are listed under v1.40609.0.
* (breaking) Removed the former key names `enduserAttribution`, `trustBootstrapLocalExec`, and `inferenceGatewayHeaders`. In a configuration that still uses one, the name is now an unrecognized key: its setting no longer applies and the deprecation notice no longer appears. End-user attribution is then on, except in the Windows registry, where names ignore case and `enduserAttribution` still reads as `endUserAttribution`. A `bootstrapUrl` set by device management (on Windows, machine policy only) is trusted without asking each user. No custom inference headers are sent. Use `endUserAttribution`, `trustBootstrapDelivery`, and `inferenceCustomHeaders` instead. The former extension key names are under General.
* Changed `disabledBuiltinTools`: a `WebFetch` or bare `Bash` entry added by device management now also applies to Cowork and Chat conversations already open.
* Changed `disableNonessentialServices` so that it no longer turns off Chart.js, Grid.js, and Mermaid in artifacts, which now come with the app.
* Changed `managedMcpServers`: an entry whose `toolPolicy` is malformed is no longer dropped. It is kept with that tool, or every tool, blocked, and a configuration error is reported.
* Changed `sshTransport` (beta) on every platform: a value that cannot be read, such as a misspelling, now counts as `builtin` instead of the default engine.
* Changed OAuth-protected MCP connectors to ask you to sign in again once after this update, and again whenever a connector's URL changes.
* Changed the Setup window's `.reg` export to write machine policy (`HKEY_LOCAL_MACHINE`) instead of user policy (`HKEY_CURRENT_USER`); importing the file now needs administrator rights, and deploying it as user policy means replacing `HKEY_LOCAL_MACHINE` with `HKEY_CURRENT_USER` first.
* Changed which hosts the agent's tools reach automatically: your inference provider's, gateway's, and OTLP collector's hosts and `api.anthropic.com` are no longer added to `coworkEgressAllowedHosts` for you. List them if your agents' shell commands, web fetches, or http hooks call them.
* Fixed "Save image" and "Copy image" failing in the Code tab.
* Fixed a connection delay when Claude started before the configuration server was reachable; Claude now retries when you wake or unlock the computer, or return to the app.
* Fixed Auto permission mode being greyed out as "Not available for the selected model" in the Code tab for the Claude Haiku model that supports it, which caused new Code sessions to start in Accept edits.
* Fixed conversations disappearing from the sidebar and not opening when `coworkTabEnabled` is `false`. This affected Cowork tasks, including conversations started from the home screen while Unified Claude (beta) was on. They now stay listed and open read-only until Cowork is re-enabled.
* Fixed Cowork not starting a task when the organization's model list had not loaded. Cowork now waits a short time for the list, then starts the task or shows why it cannot.
* Fixed file edits in an SSH worktree session on a Linux host sometimes landing in the main checkout or another session's worktree.
* Fixed MCP connector sign-in failing through explicit OAuth endpoints for identity providers whose issuer has a path.
* Fixed model pickers showing no Effort control for newer models when `modelCatalogEnabled` is `false`; picker names, descriptions, and recommended effort levels now follow the catalog bundled with the app.
* Fixed scheduled Cowork tasks that never started on a computer where Claude's workspace fails to start; due tasks now start without the workspace after about ten minutes, with commands that need the workspace failing in those runs.
* Fixed the "Strict sandbox mode" switch under Settings › Claude Code, and the /status card's Sandbox row, showing strict mode as off when your organization's configuration already enforces it.

**v2.31226.1**

2026-10-09

Bundled Claude Code version: 2.1.295.

**General**

* No user-facing changes.

**Code**

* No user-facing changes.

**Cowork**

* No user-facing changes.

**3P**

* Changed MSIX installs on Windows so that programs started through Git Bash in a session end when the app updates instead of staying open.
* Fixed every request failing on a 1M-context model when the inference gateway or cloud provider refuses the 1M-context capability; the request is now resent without it.

**v2.31226.0**

2026-10-08

Bundled Claude Code version: 2.1.293.

**General**

* Added skills and local MCP servers to Settings > Import where importing this computer’s third-party history is on: skills saved in Claude (third-party) upload to your own skills automatically, and local MCP servers can be added and started after you confirm the command and settings each one runs with.
* Fixed chats showing "Page not found" when they could not be loaded because of a server or connection problem; the page now says the chat could not be loaded and offers a retry.
* Fixed dictation continuing to record after you let go of the microphone button, when holding it was the first microphone use since the app started.
* Fixed messages being sent under a different organization after the page switched organizations: a message held up by a sign-in prompt is no longer sent, one reported as not sent returns to the message box instead of sending later, and a stopped button or reply send now says why.
* Fixed programs that a session started, such as MCP servers, and the helper processes of local MCP servers staying running on Linux after the app crashed or was force-quit.

**Code**

* Changed environment variables to live on your saved environments: "This computer" starts clean, existing machine-wide variables are copied into the environments created for you, and the session’s Environment card shows the saved environment you started from.
* Changed SSH sessions to stop continuing an interrupted task on their own: select the session in the sidebar to resume it, a stopped task shows a message with Try again instead of nothing to press, and a task dropped when the host’s sign-in expired while the app was closed now says so.
* Fixed closing the window with the menu-bar icon turned off (Windows and Linux) stopping running sessions without the "Claude is still working" prompt.
* Fixed group delete of Code sessions: when uncommitted changes turn up partway through in a worktree folder the confirmation had not listed, that session is now kept with a notice.
* Fixed SSH sessions dropping their connection while idle or loading a large file, failing on hosts that print a notice before file transfer, staying at "Setting up plugins...", asking you to sign in when retrying was enough, and losing earlier messages on Windows hosts using cmd.exe or PowerShell.
* Fixed the Files pane losing unsaved edits: leaving the session with Auto save off now prompts first, and a file deleted, moved or changed on disk no longer discards your edits or mishandles the next key press.

**Cowork**

* Improved computer use on macOS: it no longer saves into hidden folders or types into an app that is not responding, menu commands are no longer reported as disabled after an app was briefly busy, screenshots show under the right step, and text is no longer reported as typed when nothing was.
* Fixed a scheduled task created while the task list was still loading overwriting the prompt of an existing task of the same name.
* Fixed Claude asking for access to a folder the session already had, which left scheduled runs waiting on an approval nobody was there to give.
* Fixed plugin installs, updates and marketplace refreshes sometimes failing or leaving a plugin missing from the list when started right after another, and a removed marketplace leaving an entry behind that could block adding another marketplace with the same name.
* Fixed scheduled tasks skipping a tool that an organization’s approval policy marks "ask": the run now shows the approval prompt and waits, and a newer run of the same task retires an earlier run’s unanswered prompt.
* Fixed the "Scheduled task failed" notification not appearing when a scheduled task’s sandbox could not start.

**3P**

* Added `desktopHome` for Unified Claude (beta), which combines Chat and Cowork into one experience, with Cowork’s agentic capabilities: set it to `standard` to turn Unified Claude on, to `off` to turn Chat and Cowork off entirely (Code is not affected), or leave it out of your configuration to stay on the current Chat and Cowork split until November 10, when Unified Claude goes on for all orgs. While the key is set, `chatTabEnabled`, `chatAdvancedFileAnalysisEnabled` and `coworkTabEnabled` have no effect. A value the app does not recognize, such as `Standard`, reads as `off`.
* Added `otlpAttrMaxChars`, which sets the length at which Cowork tasks and Code sessions cut captured content, such as a raw API body, in the OpenTelemetry export (256 to 15,000,000 characters; 61,440 when unset).
* Added more to what `claudeAiImport.automatic3pImport` brings to a computer’s new organization: Cowork artifacts, projects, memory and global instructions, scheduled tasks from Cowork and Code, uploaded plugins, saved skills, and the optional plugins a user had on from the organization’s plugins directory or a marketplace served from its gateway’s or bootstrap server’s own address.
* Added two switches for `desktopHome` to the Setup window’s Allowed surfaces section: "Opt into the new Chat and Cowork unified view" and "Chat and Cowork unified view". While the key is set, Allow Chat, Allow Cowork and Advanced file analysis are hidden (their values are kept), and one "Chat and Cowork unified retention period" sets both retention periods.
* Changed `allowedWorkspaceFolders`: in SSH sessions Claude’s file tools can no longer modify a folder marked `ro`, as in a local Code session. Not enforced on Windows hosts, or on a host with Claude Code managed settings of its own; the key’s help text lists the other limits.
* Changed `inferenceModels[].prefer1m` and `modelPrefer1mContext`: each model that offers 1M and has the preference now shows as one model picker entry, with no standard entry beside it. New sessions on it use the 1M context window, also for people who had picked the standard entry; sessions already started keep theirs. Before, the preference only moved the starting selection, and only for the first model.
* Changed what `claudeAiImport.automatic3pImport` does without asking: the Cowork memory and global instructions it now brings over are used at once, and the scheduled tasks, plugins and skills arrive on or off as they were; only a brought-over project’s instructions wait for the user to accept them before new tasks use them. This can also reach computers that moved under an earlier release, at their first launch on this version.
* Removed the "Send to cloud" option from the Code tab’s suggested-task cards, which third-party deployments cannot use.
* Fixed a skill switched off in Customize still being offered to Claude and still running when asked for by name, and a skill deleted there still being offered in a Code session that was already running.
* Fixed Claude’s file edits in a worktree session sometimes landing in the main checkout or in another session’s worktree, except in SSH sessions on a Linux host over OpenSSH.
* Fixed Cowork tasks failing to start on Linux when the memory index is very long.
* Fixed the "Can’t reach" connection warning appearing when the inference provider is reachable but slow to respond.
* Fixed the command palette’s first row ("New chat" or "New session") not starting a conversation.
* Fixed the model picker showing identical rows when the model catalog or an administrator’s model list gives several model ids one name: each such row now shows the part of its id that differs, and its full id on hover.
* Fixed the OpenTelemetry export counting sessions nobody opened: background reads of the Code tab’s slash command and agent lists no longer send records or add to `claude_code.session.count`.
* Fixed tool calls to an OAuth-authenticated server in `managedMcpServers` failing until the next scheduled token refresh when the server rejected the token early, sometimes with a blank error, and failing for up to 30 minutes after the device came back online from a long offline period.

**v2.26454.2**

2026-10-07

Bundled Claude Code version: 2.1.293.

**General**

* No user-facing changes.

**Code**

* No user-facing changes.

**Cowork**

* No user-facing changes.

**3P**

* No user-facing changes.

**v2.26454.0**

2026-10-06

Bundled Claude Code version: 2.1.289.

**General**

* Fixed a reply or tool step that fails to draw taking the whole chat down with it; the reply now shows as plain text, the step reads “Couldn’t load this.”, and the rest of the chat stays.
* Fixed editing a message spoken in voice mode, which could cut the conversation back to its first message; the edit now shows a notice and keeps your words instead.
* Fixed image and document attachments failing to load on Ubuntu 22.04, Debian 12 and other older Linux distributions.
* Fixed installed plugins disappearing after a plugin was uploaded at a moment when the app could not read its list of installed plugins.
* Fixed the app crashing shortly after launch for people with a very large number of Cowork tasks.
* Fixed the whole app closing when a built-in browser tab whose page had crashed was resized, reloaded, or switched to a device size.

**Code**

* Fixed a new session quietly switching to Local, and running the prompt on this computer, when the picked Remote Control computer or cloud environment went away while you were typing.
* Fixed Cmd+Q, the Quit menu item and the tray Quit skipping the “Claude is still working” prompt and stopping running sessions without asking.
* Fixed file edits being skipped in SSH sessions on Linux hosts that use a worktree while the app is closed or the computer is asleep.
* Fixed new sessions where Claude couldn’t take actions in the app, such as changing settings, opening files in your editor, or keeping your computer awake.
* Fixed SSH sessions stopping with no message, or sitting idle instead of picking up where they left off, after Claude Code restarted on the remote host; the session now shows an error with Try again and resumes when reopened.
* Fixed typed messages, pasted images and attached files being lost when a message failed to send, or when a new session failed to start or was stopped while starting.

**Cowork**

* Changed computer use on macOS to no longer edit or save hidden files and folders in your home folder, such as `~/.vimrc` or `~/.aws`.
* Fixed a scheduled task that was moved to the cloud showing up as a separate paused task on this computer when cloud tasks failed to load, where turning it on could run the task twice.
* Fixed Claude being unable to use document menu commands, such as New Slide or Undo in Keynote, or to click and drag on some canvases while the app stays in the background.
* Fixed Cowork tasks failing to start in a second copy of the app running on the same Windows account.
* Fixed the app freezing when a second message was sent to a new task before the task had finished starting.

**3P**

* Added `claudeAiImport.allowedOrganizationUuids`: the Claude.ai organizations users may import chat history from. When set, users can import only by signing in to Claude.ai, and only from an organization on the list; importing from a file is turned off.
* Added `microsoftAuthDefaultAccount`: when set to `enabled`, Connect on the Microsoft 365 connector on Windows signs in with the work account already signed in to Windows, with no account picker. Defaults to `disabled`.
* Added a “Use a different account” button and a line showing the signed-in account to the Microsoft 365 connector.
* Added an event sent to your OTLP collector when an SSH host isn’t running the sandbox your configuration asks for.
* Added the `desktop_claude_ai_import` event to the desktop OpenTelemetry export at log level `info`: it is logged for each Claude.ai history import made by sign-in or from a file, and for an import by the built-in Claude.ai sign-in it names the organization the history came from.
* Changed `inferenceGatewayAuthScheme: "sso"` to have no end date in this release and later: if `inferenceCredentialKind` is not set, they keep reading `sso` as `inferenceCredentialKind: "interactive"` after October 7, 2026. Earlier releases still stop accepting it on that date.
* Changed connectors on a computer login that several people share: each person now keeps their own built-in and OAuth connector sign-ins. A different person who signs in starts with their connectors disconnected, and the earlier person’s sign-ins are kept for when they sign in again.
* Changed Teams chat search in the Microsoft 365 connector to need the `ChannelMessage.Read.All` permission; without it, searches return a message with a consent link. Grant Entra admin consent, then set Access (`scope`) to the permissions the connector already uses plus this one, and have users reconnect.
* Fixed organization plugins a user installed disappearing after the admin’s plugin folder was redeployed.
* Fixed saving a skill with a very long description causing every skill kept on this computer to be removed. A description over 1,024 characters is now refused with the reason.
* Fixed the Microsoft 365 connector’s Access setting replacing the default permissions (mail, calendar, files) with a single permission when an administrator added one. Access now shows the defaults as selected, so adding one keeps the rest, and a custom list can be reset to the default.

**v2.19675.1**

2026-10-05

Bundled Claude Code version: 2.1.288.

**General**

* No user-facing changes.

**Code**

* No user-facing changes.

**Cowork**

* No user-facing changes.

**3P**

* Added read-only access in Chat to folders you add to a project after this update; to use a folder added earlier, add it to the project again and start a new chat.
* Fixed skills uploaded as a `.zip` or `.skill` file keeping only their `SKILL.md`; the archive's other files are now saved, and renaming a skill keeps them.
* Fixed skills with names in other scripts or with punctuation not being found by Cowork and Code sessions, and skill uploads being refused when the zip holds very compressible files or keeps `SKILL.md` deep inside a repository download.

**v2.19675.0**

2026-10-01

Bundled Claude Code version: 2.1.286.

**General**

* Fixed a crash when opening a tool step whose details list a word such as "constructor".
* Fixed a message that failed to send sometimes looking sent, with Claude still working, or disappearing if you had already started typing the next one; a message that cannot be sent now offers Retry.
* Fixed conversations failing with a request error on every later message after a connector, tool or hook returned an unusually shaped result.
* Fixed Quick Entry on macOS discarding your message when an attached file had been moved, deleted, or could not be read before you sent it; the message is now sent without that file and a notice says so.
* Fixed the Windows app failing to start when the Google or Chrome folder under `LocalAppData` is a junction.
* Removed computer use on macOS 13 and earlier, where its screenshots could never be taken; it requires macOS 14 or later. The Computer use section in Settings now stays visible and explains why when computer use is unavailable.

**Code**

* Added comments on lines of an open file in the Files pane: click the + beside a line, or select text and choose Add comment, and the comment is sent with your next message.
* Fixed a finished session showing as working again after a model switch, a built-in slash command such as `/plan`, or a `!` command Claude did not answer, which could hide the usage-limit notice, make Try again send an extra message, or count a resumed turn's time from the wrong point.
* Fixed a session preset's permission mode not being applied when the preset also changed the model.
* Fixed Claude not being able to run commands in the Terminal panel on Windows.
* Fixed new sessions in organizations with Claude Code zero data retention keeping their first few words as their name; they now get a generated title a few seconds after they start.
* Fixed Claude Code failing to start on some Macs right after a desktop update.

**Cowork**

* Fixed a reply still showing as waiting on you after its sign-in request had expired.
* Fixed a tool request that was restored without its details being approvable before the details arrived; its card now waits for them and offers only Deny.
* Fixed Claude clicking the wrong item, missing an open menu, or bringing the app to the front in apps such as Slack while working in the background.
* Fixed network requests failing on corporate networks where the proxy is set by a one-word host name, and the sandbox being left without a proxy until the app restarted when the proxy auto-config (PAC) file failed to download, such as right after a VPN switch.
* Changed scheduled tasks that Claude creates for you to use "Automatically approve" by default where your organization allows it, so their runs use tools without asking first and pause only when something looks unsafe. Not in third-party deployments where tasks run on your computer.

**3P**

* Added Excel, Word and PowerPoint previews in the Code tab when Claude's workspace isn't running yet: Excel opens in the document viewer, and opening a Word or PowerPoint file starts the workspace.
* Added the Linux spellcheck dictionary download to the Egress Requirements list; on Linux, `disableNonessentialServices` now also skips that download and turns spellcheck off.
* Changed the default context window for Opus 4.7 and later, Sonnet 5 and later, and Fable 5 and later to 1M tokens behind a gateway or custom base URL; previously 200K unless the "1M context" option was picked.

**v2.16120.0**

2026-09-29

Bundled Claude Code version: 2.1.284.

**General**

* Added creating a Google Doc, Sheet or Slides deck from the new chat's Output picker with a connected Google Drive, and fixed the Google pane showing "Owner unknown".
* Fixed a failed message reappearing over newer typing, dictated text dropped when a queued message sent, the first message after a voice conversation replying to an earlier response, and a new chat from the command palette sending into an open incognito chat or being lost.
* Fixed editing a sent message starting from text missing parts of what you sent, attached files disappearing when you typed a reply to Claude's question card, a removed text file still being kept among the chat's files, and large documents from a connected app blocking sending.
* Fixed problems while a chat was open in its own window: the conversation could jump during streaming when the main window was minimized, usage and credits buttons in the main window could stop working, and the browser, artifact, and file preview panes could go blank.
* Fixed Quick Entry: prompts sent while the app was still loading could be lost, files sent to an existing chat lost their names (leaving text, code, and Office documents unreadable to Claude), and using it right after an app update could crash the app.
* Fixed the whole chat being replaced by an error screen when one of Claude's cards (such as a weather or map card) failed to draw; the card's place now says "Couldn't load this." and the rest of the conversation stays open.
* Fixed `/docx`, `/pdf`, `/pptx` and `/xlsx` being rejected as unknown skills and missing from the Cowork slash menu, and removed Cowork-only skills from the Code tab slash menu, where they could not run.

**Code**

* Changed Max effort to apply to the current session only, as in the Claude Code CLI, so new sessions no longer start at Max, and fixed changing the effort level in an open session also changing which model new sessions start on.
* Changed worktree cleanup: a session's worktree is kept until the session is archived, however long it sits idle, and worktrees you or the CLI create under `.claude/worktrees` are never removed by the app.
* Fixed archiving a session deleting uncommitted work in a worktree created before the worktree location was changed, on macOS and Linux.
* Fixed Code sessions in a worktree being refused with "This workspace isn't trusted" and never showing the trust dialog, and forked sessions being stopped by a workspace-trust check on their own worktree after an app restart.
* Fixed SSH sessions reopening idle instead of continuing the interrupted task when Claude Code on the remote host had stopped while the app was closed, and SSH connections on Linux not using the ssh-agent from your shell startup files.
* Fixed the main window being replaced by an error screen when a popped-out session's chat hit an error; the chat now shows Try again instead.
* Changed worktree sessions on Claude Code 2.1.275 or later to read project settings, hooks and MCP servers from the project folder you opened instead of the worktree's checked-out branch, with that folder's `.claude` config and `.mcp.json` read-only where the session runs outside it; now also on Windows SSH hosts.
* Fixed a conversation staying on an out-of-date Claude Code after an app update; when the API refuses it, sending again now resumes the same conversation on the current version.
* Fixed SSH sessions being restarted, and their running turns killed, when the remote server was slow to answer the first contact after a reconnect.
* Fixed worktree sessions on Windows sometimes being refused in repositories with a folder named `claude` in their path.

**Cowork**

* Changed organization tool policies in tasks on your computer: a connector tool set to "Restrict to Ask" now asks for your approval, including in "Skip all approvals" mode (newly started tasks only), and an ask policy on a file tool shows an approval prompt instead of refusing the call.
* Fixed "Failed to start Claude's workspace" on Windows when Claude is installed on a drive other than the system drive.
* Fixed a message sent from another window or device being stopped or lost when you restarted from or edited an earlier message at the same time.
* Fixed Office file previews that kept failing until the app was restarted when Claude's workspace got stuck; the preview now says what failed (workspace not responding, no permission to the folder, file gone) and, on third-party deployments, can restart the workspace in place.
* Fixed skills that Claude proposes or writes in a conversation being saveable from the chat cards with no instructions, which saved an empty skill or emptied the one it updated; the cards now say why.
* Fixed the Cowork data export keeping hidden characters in file names.
* Added inline playback for video outputs in the file pane, with thumbnails in the chat.

**3P**

* Added `deniedPluginMcpServers`: URL patterns for remote servers that plugins may not connect in Cowork, Chat and Code sessions (in Code sessions, matching servers from Claude Code's configuration files too). A match stays blocked even when `allowedPluginMcpServers` admits it; unset or empty blocks none.
* Changed `userPluginMarketplacesEnabled`: when set to `false`, plugin marketplaces the organization did not provision are hidden, installs and updates from them are refused, and Code and Cowork sessions are told not to load their plugins; previously only adding marketplaces was blocked.
* Removed `a-cdn.anthropic.com` and `a-api.anthropic.com` from the network requirements list under nonessential telemetry; the app has not contacted them since 2.110.0, so firewall allowlists may drop them, and leaving them in place is harmless.
* Updated the Code tab's composer to the redesigned card, with the + menu first in the row under the box, ahead of permission mode and model.
* Fixed the diagnostic report's network reachability check and the Setup window's connectivity test reporting a server on a non-default port as unreachable, and the firewall allowlist omitting that port.
* Fixed two model picker descriptions showing in English when the app is set to another language.

**v2.9939.4**

2026-09-27

Bundled Claude Code version: 2.1.284.

**General**

* Added support for Claude Sonnet 5.5.
* Fixed sessions failing on every message with an API error caused by certain web search results or earlier extended thinking in the conversation's history.

**Code**

* Fixed the warning about a changed organization not appearing in sessions.

**Cowork**

* No user-facing changes.

**3P**

* No user-facing changes.

**v2.9939.2**

2026-09-24

Bundled Claude Code version: 2.1.281.

**General**

* Removed the Cmd+. (Ctrl+. on Windows and Linux) shortcut for showing and hiding the sidebar; Cmd+B (Ctrl+B) still does it.
* Fixed 1Password autofill filling the wrong browser tab when Claude works across several tabs.
* Fixed a message typed into a new chat or task being lost when you are asked to sign in again before sending.
* Fixed Arabic and Hebrew messages drawing quote bars and list bullets on the wrong side, and mirroring code and math.
* Fixed Code tab and Cowork sessions failing to start on some Macs that had updated to version 2.9939.1.
* Fixed copying part of a reply that contains math pasting scrambled text instead of the formula.
* Fixed plugins that contain a `.zip` file never installing in the app after being enabled on claude.ai.
* Fixed the app failing to start on some Windows machines after updating, with the error "Cannot create a stable subkey under a volatile parent key".

**Code**

* Changed session deletion to also remove the session's Claude Code transcript and related files from your computer, so `claude --resume` can no longer reopen it.
* Fixed a new session's first message failing with "does not support this model" right after an app update, while the Claude Code version its model needs was still downloading; the message now waits for the download.
* Fixed Auto mode sometimes denying a request you had just typed as if you had not asked for it.
* Fixed earlier messages sometimes not loading when you scroll up in a long session.
* Fixed SSH connections failing with "no route to host" to machines on your local network from a Mac where a Homebrew or other non-Apple `ssh` is first on `PATH`, and with "SSH master exited before the connection was established" from a Windows computer using the new connection engine to a Windows host whose login shell is `cmd.exe`.
* Fixed the app using a full CPU core on Windows after archived sessions' worktrees were cleaned up.

**Cowork**

* Fixed Download in the chat's file pane failing for a document Claude saved to your project.
* Fixed scheduled tasks with an empty description showing no prompt, with Run now disabled, edits failing, and Move to cloud blocked.
* Fixed sessions failing to start on Windows for accounts with many connected folders, on standard deployments; third-party deployments are covered only where Auto mode is offered in Cowork and no model's effort is capped.
* Fixed sessions failing to start with a "Claude Code crashed" error on some Windows MSIX (enterprise-packaged) installs.
* Fixed the new-task screen still offering a model an organization admin had turned off, which made the new task fail.
* Fixed the workspace on Windows failing to start with "VM service not running" until the computer was restarted, after its background service had stopped; the app now starts the service again itself.

**3P**

* Added the extended-thinking switch beside the effort control in the Cowork message box.
* Changed `allowedPluginMarketplaces`: a `url` marketplace's `credentialHelper` can print a JSON object of HTTP headers (the form a managed MCP server's `headersHelper` prints), which are sent on every request to that marketplace, in addition to the existing token and credential-line forms.
* Changed `autoModeEnabled`: unless it is `false`, new Code tab sessions now start in Auto mode where the selected model supports it, and when the key is not set the Code tab now offers Auto mode (previously only when it was `true`). Cowork and Chat are unchanged: only `true` offers it in Cowork, where sessions still start by asking before each action unless the user last picked "Automatically approve". Set the key to `false`, or `disableAutoMode` to `"disable"` in Claude Code's `managed-settings.json`, to keep Auto mode off.
* Changed `deploymentDisplayName` to also stand in for your organization's name in dialogs and messages that otherwise show the inference provider's name.
* Changed `inferenceIdpOidc.resource` (and `inferenceGatewayOidc.resource` in existing gateway configurations) to also accept an identifier with a scheme of its own that is not a web address, such as an AD FS relying-party identifier (`urn:…`), which is sent exactly as written; URLs and values without a scheme behave as before.
* Changed Code and Cowork sessions on a gateway configured with `inferenceGatewayAuthScheme: "x-api-key"` to send no nonessential Claude Code traffic (usage telemetry, error reports, release-note and registry fetches) to `api.anthropic.com`, as when `disableNonessentialTelemetry` is `true`.
* Changed Code and Cowork sessions to start Claude Code with fast mode turned off; `/fast` now reports that fast mode is not available.
* Changed Code tab sessions to ignore every Claude Code provider-selection environment variable set in the user's own environment or in the app's Settings (most were already ignored); the managed configuration alone selects the inference provider.
* Changed connectors on a computer login that several people share: when a different person signs in to the app, the built-in and OAuth connectors now start disconnected and have to be connected again; signing out and back in as the same person keeps them connected.
* Changed managed MCP server connections (`managedMcpServers` and MCP servers from organization plugins) to no longer follow HTTP redirects: a server whose URL redirects now reports a configuration error, so give the server's final address.
* Changed the built-in browser under the default `builtinBrowserDefaultDomainPolicy: "allow"`: Claude now asks before each of its actions on a site that Anthropic's site-safety list flags for confirmation. Only a site listed in `builtinBrowserAllowedDomains`, which applies under `"block"`, skips that confirmation; sites the site-safety list blocks stay blocked under either policy.
* Fixed Code tab sessions on Windows computers without Git for Windows refusing every shell command with "Enterprise policy requires sandboxing".
* Fixed Cowork cost and token usage metrics sent to `otlpEndpoint` being dropped by some OpenTelemetry backends as too frequent; Cowork sessions now export once a minute, Claude Code's default, as the Code tab does.
* Fixed gateway and Bedrock `external-idp` sign-ins through your organization's identity provider running out with no warning when the provider issues no refresh token; the "Your session expires in …" notice now appears ahead of time.
* Fixed read-only tools from managed and built-in MCP servers showing the approval warning meant for tools that can modify data; they now offer "Always allow" unless `mcpPersistentAlwaysAllowEnabled` is `false`.
* Fixed republished plugins from a pinned organization marketplace reaching users only after a restart: a configuration change that only moves `manifestSha256` or a commit `ref` on existing `allowedPluginMarketplaces` entries now applies to the running app.
* Fixed the app's own OpenTelemetry events being rejected with a "401 missing_token" error by a gateway that users sign in to directly and that is also the `otlpEndpoint`.

**v2.7032.0**

2026-09-22

Bundled Claude Code version: 2.1.280.

**General**

* Fixed a chat message sent with no network connection appearing to send for about a minute before failing; it now fails within a few seconds and says you went offline, and a connection that has gone quiet after your computer wakes or your network changes reconnects right away.
* Fixed a message sent while Claude is still working sometimes being ignored, and sometimes landing out of order in the transcript with the step before it looking unfinished.
* Fixed Claude becoming the default app for files such as .md and .docx, and Windows asking which app to use for files that already have a default app. Claude also no longer appears in the macOS "Open with" menu for Excel and PowerPoint files; "Other…" in that menu still opens them in Claude.
* Fixed editing a message while another reply is still running losing your edited text when the server refuses the edit; the editor now reopens with your words.
* Fixed the app freezing for a few seconds after launch or reload on some machines, most often on Windows.
* Fixed the whole window being replaced by a "Couldn't finish loading" screen when a chat's side panel failed to download; the chat now stays open and the panel's button shows the problem with a Retry button.

**Code**

* Changed SSH sessions on the new connection engine (the computer's own OpenSSH, the default on macOS and Linux) to run the MCP servers from your desktop settings under Claude Code on the remote machine, so their tools keep working while the app is closed; the session's MCP list says when one isn't installed there or the host already has its own.
* Fixed Claude asking for approval before every terminal command while Remote Control was on, even when you were typing at your computer; it now asks only when the work was started or steered from another device, and that card can turn Remote Control off for the session.
* Fixed long delays in large repositories when starting a new worktree session and when archiving or deleting a session, including the app freezing for up to half a minute on macOS when the repository has a very large `node_modules` folder.
* Fixed resuming a session failing with "this session's branch is checked out somewhere else" when only the session's own worktree, in the app's worktrees folder, had the branch checked out.
* Fixed sessions starting slowly, and already-open sessions briefly stalling, when many sessions are open.
* Fixed sessions that were waiting on your reply being auto-archived shortly after the app restarted, and the sidebar losing their needs-input marker on restart.
* Fixed SSH connections on some Windows computers failing with "spawn EPERM" or never asking for a password, and connections failing over a private key file that other accounts could read; the app now falls back to its built-in SSH engine, or makes the key file private, and connects.
* Fixed two causes of repeated requests to sign in again: a brief network interruption no longer signs the Code tab out while Chat stays signed in, and a sign-in renewal is no longer thrown away when the server's answer arrives just after a 30-second limit.

**Cowork**

* Added the health-data consent dialog and the Microsoft 365 work-account notice before a connector is added from a chat suggestion or the suggested-connectors card.
* Fixed "Couldn't delete this task" on Windows when deleting a task that was running or had just finished.
* Fixed built-in and account skills loading without the Skill tool; they load through it again, as plugin skills do, so references to a skill's own folder resolve.
* Fixed connector suggestions in chat offering Connect for a connector your organization has not enabled, which then failed with a permissions message; the suggestion now offers Request where your organization accepts connector requests, and otherwise says to ask an organization owner.
* Fixed messages that start with a file path or file name, such as `/tmp/notes.txt`, being refused with an "Unknown skill" error instead of being sent.
* Fixed workspace setup failing on every launch after a corrupted download, including with the offline installer.

**3P**

* Added `inferenceCredentialKind: "external-idp"` on the gateway and Bedrock providers: users sign in through your organization's OpenID Connect identity provider, configured with the shared `inferenceIdpOidc` and `inferenceIdpAuthFlow` keys (system browser by default, or the OS Microsoft Entra broker), and the user's token is sent as the Bearer credential on every inference request; on Bedrock it goes to a proxy that validates the token, so `inferenceBedrockBaseUrl` is required and the models must be listed in `inferenceModels` (no model discovery). The gateway-only spellings (`inferenceCredentialKind: "interactive"` with `inferenceGatewayOidc` and `inferenceGatewayOidcAuthFlow`) are deprecated with no end date and keep working.
* Added `keepAwakeEnabled`: set it to `false` so Claude never keeps the computer awake; the keep-awake switches in Settings, the Scheduled page and the Code tab are hidden. Scheduled tasks themselves stay on.
* Added `mcpScheduledTaskApprovalLifetimeDays`: limits how many days a scheduled task in Cowork or the Code tab may reuse a lasting MCP-tool approval before it asks again. The lasting option is offered even while persistent tool approvals are turned off, and `0` removes it.
* Changed performance timing telemetry (part of essential telemetry) to go to `claude.ai` first instead of straight to Datadog, so essential telemetry now also needs `claude.ai`: most configurations already have that host on their network requirements list under auto-updates or nonessential telemetry, and one that sets `updateViaUpdatesHost` or `disableAutoUpdates` together with `disableNonessentialTelemetry` now lists it under essential telemetry. Datadog's intake hosts stay on the list as the fallback route.
* Removed a temporary vendor-specific exception from custom connector validation: OAuth authorization server metadata that declares an issuer not matching the metadata URL now fails validation again.
* Fixed a crash on Windows that could close the app while the Microsoft 365 connector or another Microsoft Entra sign-in was talking to the Windows account broker.
* Fixed managed connectors configured with their own OAuth client connecting without credentials, instead of prompting for sign-in, when the server accepts unauthenticated connections.
* Fixed Microsoft 365 connector sign-in through Company Portal or the Windows account broker requesting only `offline_access` instead of the permissions in the connector's `scope` setting. Affected members may be asked to reconnect, and in tenants whose Entra admin consent doesn't cover every permission in `scope` they may see Microsoft's consent or admin-approval page until the missing permissions are consented.
* Fixed organization sign-in with Microsoft Entra ID asking users to sign in again after a restart when `bootstrapOidc.scopes` uses `/.default`.
* Fixed pop-out windows doing nothing: "Open in new window" and ⌘-click (or Ctrl+click on Windows and Linux) for Code tab sessions, side panes, the side chat, and Pop out on Cowork live artifacts.

**v2.2553.13**

2026-09-21

Bundled Claude Code version: 2.1.280.

**General**

* Added support for Claude Opus 5.5.
* Fixed sessions that could hang with no response after an internal error; the error is now shown.
* Fixed some conversations failing on every message with a "text content blocks must be non-empty" error, including after resuming.

**Code**

* Added `AGENTS.md` support: in a folder with no `CLAUDE.md`, Claude reads `AGENTS.md` for project instructions (not yet in third-party deployments).
* Fixed Claude being unable to read the output of its own background commands in sessions restricted by an administrator's allowed workspace folders.

**Cowork**

* No user-facing changes.

**3P**

* No user-facing changes.

**v2.2553.1**

2026-09-18

Bundled Claude Code version: 2.1.275.

**General**

* Fixed sessions failing to start or resume when their saved transcript contained a malformed entry.

**Code**

* Fixed rewinding in forked and background sessions sometimes restoring a corrupted or truncated file.

**Cowork**

* No user-facing changes.

**3P**

* No user-facing changes.

**v2.2553.0**

2026-09-17

Bundled Claude Code version: 2.1.274.

**General**

* Changed the sidebar's Pinned list to show its first 20 items, with a Show more link for the rest.
* Fixed connector and extension tools in Cowork and Code sessions failing with "expected nonoptional" when Claude left out an optional parameter that has a default.
* Fixed plugins past the first 100 in a marketplace not opening from Customize.
* Fixed Read Aloud continuing to play the old response after you regenerate, edit, or retry a reply, and cutting off early when a server error ended the read.
* Fixed some extensions that use the built-in Node.js runtime stopping with a "Server disconnected" error right after they start.
* Fixed the app closing and then failing to reopen on some Windows-on-ARM (Snapdragon) PCs installed from the Microsoft Store package.
* Fixed update restarts ending Code tab sessions and MCP servers abruptly instead of shutting them down the way quitting does.
* Fixed re-enabled plugins sometimes turning themselves back off, and new sessions sometimes starting without a plugin that was shown as enabled.

**Code**

* Added file viewing to cloud sessions, so file links in the transcript open in the app, the Files pane can search the session's files, and the Background tasks panel shows background command output.
* Fixed `!` commands and a code block's Run being dropped when the terminal was not ready; they now run within seconds, use the selected terminal tab when it is idle, show as terminal rows when sent while Claude is still working, and no longer leave the session marked as running after their output is sent.
* Fixed a case where a session could stop accepting messages after the app relaunched or the computer slept, until the app was restarted.
* Fixed a routine created with every connector removed still using all of your connectors.
* Fixed new sessions sometimes taking minutes to start while another session's worktree was being cleaned up or recycled.
* Fixed Plan mode skipping permission prompts when the Bypass permissions option is on and the session fell back to an older bundled Claude Code CLI while an update downloaded.
* Fixed turns failing with "OAuth token has expired" hours into a session; the token is now renewed in the background, and when a fresh sign-in is genuinely required the app asks before sending and keeps your message.
* Fixed sessions in large repositories starting slowly, including repositories that use a `.worktreeinclude` file, and worktrees occasionally starting without their local settings files.

**Cowork**

* Fixed plugin skills that reference `${CLAUDE_PLUGIN_ROOT}` or `${CLAUDE_SKILL_DIR}` sometimes running their commands with those paths blank.
* Fixed preinstalled Node.js packages such as `pptxgenjs`, `docx`, `pdf-lib` and `sharp` not being found by `require()`.
* Fixed search and session loading crashing on very long conversations.
* Fixed stacked permission prompts sliding up under the mouse pointer right after one is answered, which could send the next click to the wrong prompt.
* Fixed workspace updates failing with "Not enough disk space" on computers that had enough room once the update replaced the previous version.

**3P**

* Added `allowedPluginMcpServers`: when set, Cowork, Chat and Code sessions connect only the plugin MCP servers whose URL matches an entry (an empty list allows none), in addition to `managedMcpServers` and organization plugins, even when `managedMcpServers` is empty; the app also stops starting plugin MCP servers on the device, except for organization plugins. The Setup window can now author an empty list for this key and for `allowedWorkspaceFolders`.
* Added `builtinBrowserEnabled` to offer a built-in browser in Cowork and Code sessions, with `builtinBrowserDefaultDomainPolicy`, `builtinBrowserAllowedDomains`, and `builtinBrowserBlockedDomains` to control which sites Claude may open in it.
* Added `inferenceCredentialHelperWindows`: the absolute path of the credential helper executable on Windows devices, used there instead of `inferenceCredentialHelper`, so one configuration can serve Windows and macOS or Linux devices.
* Added a Salesforce preset to the plugin marketplace picker in the Setup window.
* Changed `inferenceFoundryResource`: a value delivered by a bootstrap URL the user configured themselves (in Settings or a local configuration file) now asks that user to approve it before it takes effect, as the Foundry base URL and the other providers' endpoints already do, and declining quits the app. Because the resource name is required, each such Foundry install prompts once after updating. Values delivered through device management, or by a bootstrap URL that device management set or that `trustBootstrapDelivery: true` covers, are unchanged and never prompt.
* Updated Customize to a full page with redesigned Skills, Plugins and Connectors lists (search, an Add menu, a page per item) in place of the old tables in Settings; Memory moved under Settings.
* Fixed a `Bash` entry in `disabledBuiltinTools` or `builtinToolPolicy` not applying to PowerShell commands on Windows PCs without Git for Windows; a `Bash(**)` entry is now treated as `Bash`.
* Fixed Settings > Desktop app > General on macOS offering a Voice shortcut that could not work; a Caps Lock or custom shortcut chosen earlier no longer opens the dictation bar.
* Fixed the app continuously re-fetching its configuration from the configuration server and re-testing the inference connection while the inference provider rejects the configured API key.
* Fixed the Code tab's `/status` card showing a placeholder account; it now shows your signed-in identity and the deployment name.
* Fixed the model list, organization configuration, or an MCP server occasionally failing to load right after launch when `egressProxyUrl` is set and the network is reachable only through that proxy.
* Fixed the model picker listing a model twice when a gateway's `/v1/models` endpoint returns both `<id>` and `<id>[1m]`; the pair now shows as the model and its 1M-context row.

**v2.110.0**

2026-09-15

**General**

* Added a `chromiumFlags` setting in `claude_desktop_config.json` for GPU-related switches such as `--disable-gpu`, applied before graphics start up, so users can work around GPU driver crashes and rendering issues on launch, including on Microsoft Store installs where command-line flags cannot be passed.
* Changed the error screen shown after repeated crashes or failed starts to say what happened and offer a Restart Claude button, and crash recovery now waits progressively longer between retries instead of retrying immediately.
* Fixed a new chat's first message sometimes being sent twice after a reload, failing repeatedly with "Missing files" over an attachment uploaded for an earlier chat attempt, or dropping you back to an empty new-chat page when the first reply was interrupted; also fixed an edited message being sent again each time Enter was pressed in the edit box that stays open after Save.
* Fixed the app freezing and then reloading on Windows (Microsoft Store and other MSIX installs) while an update downloaded in the background.
* Fixed the app sometimes failing to launch on Windows when its settings file briefly couldn't be opened.
* Fixed the Code tab's agent detection, output styles, and other desktop features sometimes needing you to sign in to your Claude account again after a single network or server error while that sign-in was being renewed.

**Code**

* Changed SSH and WSL sessions to keep running when left idle in the background instead of being stopped, and fixed them stalling for up to 10 minutes after each reply while the desktop app was closed or the computer was asleep.
* Removed the calendar view from the Routines page; routines now always show as cards.
* Fixed messages sent to an SSH session around a disconnect being dropped, discarded with an error, or answered with a prompt to send them again; the app now checks whether the message arrived and delivers it once the session is restored.
* Fixed permission requests and questions not appearing in popped-out windows and split panes after the main window switched away from the Code tab.
* Fixed text typed in the prompt box sometimes disappearing, along with its undo history, while a session was open.
* Fixed the app freezing on launch or session switch when a very large unsent prompt had been saved; it now comes back as an editable "Saved draft" attachment.

**Cowork**

* Fixed browser, computer use, and website access permission prompts in Dispatch sometimes being denied on their own before you could answer.
* Fixed connected-folder issues: deleting a file failed with "Could not find mount for path" when two connected folders shared a name, and Claude could see the wrong files in a newly connected folder named `.claude`.
* Fixed Cowork tasks being unable to read or update existing artifacts.
* Fixed Cowork startup problems on Windows: some tasks failed to start, a task could appear to start when your drive couldn't be reached (it now stops with a clear error), mapped network drives no longer hold up startup, and projects now load and save on virtual desktops that use profile containers such as FSLogix.
* Fixed Reconnect on an enterprise-managed connector doing nothing when your SSO session had expired; it now signs you in with SSO again, and offers signing in with your own account after a failed attempt.

**3P**

* Added `inferenceCredentialHelperArgs`: a list of arguments passed in order to the `inferenceCredentialHelper` script, so one installed script can serve several environments; when unset the script runs with no arguments, as before.
* Added `inferenceFoundryBaseUrl`: routes Azure AI Foundry requests from Chat, Cowork, and Code through a gateway or proxy you run instead of the resource's own endpoint; it takes the same value as Claude Code's `ANTHROPIC_FOUNDRY_BASE_URL`.
* Added `redirectHost` to `bootstrapOidc`, to `inferenceGatewayOidc` (interactive gateway sign-in), and to `inferenceVertexWorkforceOidc` (Vertex workforce sign-in), so organizations whose identity provider only accepts `localhost` in a registered redirect URI can complete browser sign-in; the default remains `127.0.0.1`.
* Added `scheduledTasksEnabled`: set it to `false` to turn off scheduled tasks in Cowork and Code; the Scheduled page is hidden, existing tasks stop running, and Claude can no longer schedule new work.
* Added effort and default-model controls: `defaultModelEffort` sets the effort level the default model starts at, `maxEffort` on an `inferenceModels` entry hides that model's higher effort levels and holds Code sessions to the cap, and `alwaysStartWithDefaultModel` starts every new conversation or task on the default model and stops saving a person's model and effort changes as their default. The Code tab also now uses the standard model picker, with effort as its own control beside the model name.
* Added model catalog support: model names, descriptions, and thinking or effort options in the model picker now follow Anthropic's published Claude Code model catalog, matching what first-party users see, with your configured model list and order unchanged. By default the app fetches the signed catalog from `downloads.claude.ai` (the host it already uses for workspace and Claude Code downloads) every 5 to 15 minutes and keeps the last catalog it fetched, or the copy bundled with the app, when that host cannot be reached; set `modelCatalogEnabled` to `false` to keep the app's built-in labels and make no catalog request, or `modelCatalogUrl` to fetch the catalog and its signature file from a mirror inside your network instead (the document is still verified against the key built into the app).
* Changed Chat to stop asking for approval when Claude hands back a file it produced and, with advanced file analysis on (`chatAdvancedFileAnalysisEnabled`), at each step of analyzing an attached file, matching Cowork; connector actions still ask. To keep the per-step prompt in Chat and Cowork, add `"Bash": "ask"` to `builtinToolPolicy`.
* Changed the Cowork workspace's and other native log files on macOS to be written to `~/Library/Logs/Claude-3p` with the rest of the deployment's logs instead of `~/Library/Logs/Claude`.
* Changed MCP tool permissions: entries in `managedMcpServers` and `orgPluginSettings` now apply to MCP servers from any installed plugin, including ones that run locally, a `managedMcpServers` entry can use `transport: "policy-only"` to set tool permissions for a server a plugin provides without declaring how to launch it, and permission rules now also apply to tools whose names contain characters such as dots or spaces.
* Changed SSH connections in Code sessions on macOS and Linux to run through the OpenSSH `ssh` program on the device by default, so the organization's own SSH setup (for example Kerberos sign-in and `ssh_config` options) applies; set `sshTransport` (beta) to `builtin` to keep the app's built-in SSH library.
* Fixed "Instructions for Claude" in Settings appearing blank right after saving, and profile settings switching to a different saved copy after a launch that asked the user to sign in.
* Fixed Duplicate saving an empty copy of a configuration, and Claude API key sign-in overwriting a saved configuration, when the configuration's file could not be read, for example while another program briefly had it locked.
* Fixed sign-in guidance when the deployment's credential has no sign-in to repeat: authentication error cards now show that credential's own guidance instead of asking to sign in again, the sign-in card says what failed when sign-in succeeded but the organization's configuration could not be loaded, and a gateway 403 is reported as a provider error instead of a request to re-enter credentials.
* Fixed the model picker listing the same model name many times when a gateway returns several models under one display name; the extras now appear under More models, labelled by the part of the model ID that differs.
* Fixed scheduled tasks silently not running after the provider sign-in (such as AWS IAM Identity Center) had expired; they now wait and run once you sign in again, and the "Scheduled task failed" notification now appears when a task could not start.

**Resolved: Cowork on Windows**

2026-09-14

Microsoft has released a Windows update that fixes the issue where Cowork could not reach your files on Windows PCs. Install the latest Windows update and restart your PC. On Windows 11 24H2 and 25H2 the fix is [KB5129195](https://support.microsoft.com/en-us/servicing/os/windows-11/2026/09/kb5129195-windows-11-24h2-25h2-security-update). On Windows 11 23H2 the fix is [KB5129242](https://support.microsoft.com/en-us/servicing/os/windows-11/2026/09/kb5129242-windows-11-23h2-update). On Windows 10 21H2 and 22H2 the fix is [KB5129236](https://support.microsoft.com/en-us/servicing/os/windows-10/2026/09/kb5129236-windows-10-21h2-22h2-update). No Claude Desktop update is needed.

**v1.52386.6**

2026-09-13

**General**

* Updated the bundled Claude Code CLI to version 2.1.270.
* Fixed organization plugins enabled through Claude Code's managed settings not loading; they load from the next session.
* Fixed sessions with a very large prompt getting permanently stuck on a "Prompt is too long" error.

**Code**

* Fixed users sometimes being told a model they have access to is restricted, and a running session silently switching to the organization's default model.

**Cowork**

* No user-facing changes.

**3P**

* No user-facing changes.

**v1.52386.3**

2026-09-11

**General**

* No user-facing changes.

**Code**

* No user-facing changes.

**Cowork**

* Changed the automatic move of scheduled tasks to the cloud, for accounts where it has started: the app now waits about a minute after the computer wakes, and while offline checks again each minute, instead of trying at once and then waiting hours after a failed try.
* Fixed two problems with local projects that are moving to claude.ai, for accounts where that move has started: a project could refuse new tasks for hours while part of its memory copy waited on the server (it now accepts new tasks and the copy finishes in the background), and memory files shown in a moved project's earlier tasks would not open.

**3P**

* No user-facing changes.

**v1.52386.0**

2026-09-10

**General**

* Changed messages sent while Claude is still replying: they now wait in the conversation looking like sent messages, the first waiting message offers Send now, which stops the current reply and sends it next, and Cmd/Ctrl+Enter sends your message right away, interrupting the current turn.
* Fixed Claude's clicks, scrolls, screenshots, and page scripts in the built-in browser stalling, timing out, or failing while the browser pane was hidden or the window was minimized or in the background, and fixed elements picked with "Select element" reaching Claude without their styles or with a screenshot of the wrong part of the page.
* Fixed links that open a new tab to claude.ai or claude.com pages, like Upgrade buttons and some download links, doing nothing when clicked; they now open in your default browser.
* Fixed sites on a private network (VPN, Tailscale, or intranet hosts) loading without their styles, scripts, or data in the built-in browser, and URLs typed into the built-in browser in cloud sessions not reaching private-network sites.
* Fixed the app window resetting to its default size and position after an update or a display change.

**Code**

* Added a default transcript view setting: choose whether new sessions open in the Normal, Thinking, or Verbose view from Settings > Claude Code, or make the current view the default from a session's Transcript view menu. The choice syncs between the desktop app and claude.ai.
* Fixed Code sessions failing to start on some Microsoft Store and MSIX installs on Windows.
* Fixed model changes being refused with a message saying organization-managed hooks could not be checked, for some organizations that manage Claude Code plugins; the session now restarts on the chosen model.
* Fixed sessions failing to start on Windows for accounts with many plugins installed.
* Fixed several SSH session issues: hosts slowly accumulating leftover background processes from older Claude versions until sessions there failed, sessions from one computer being ended when a second computer's Claude app cleaned up the same host, sessions permanently losing their connection after a saved connection's host or port was edited, and history missing its newest messages soon after launch or a reconnect.
* Fixed WSL sessions failing to start or reconnect, including background reconnects right after an app update, when WSL reported a momentary error.

**Cowork**

* Changed what happens on Windows PCs where a Windows update released September 8, 2026 prevents Claude's workspace from reaching your files: the app now names that cause instead of deleting and reinstalling the workspace. This does not fix the underlying problem, and the workspace still can't reach your files on those PCs.
* Fixed a session appearing stuck running when an organization hook blocked a message; the reason the message was blocked is now shown.
* Fixed an Office file preview sometimes showing "Failed to load PDF document" instead of the spreadsheet or document view.
* Fixed long-running tasks failing with an authentication error after the app renewed your sign-in in the background; the running task now picks up the renewed sign-in and continues.

**3P**

* Added `coworkVmIpv6Enabled`, which gives the Cowork workspace VM an IPv6 address and route so the agent's tools can reach IPv6-only hosts through the device's own IPv6 connectivity. macOS and Windows; off by default. `coworkEgressAllowedHosts` still decides which hostnames the tools may reach.
* Added `sshTransport` (beta), which chooses the SSH engine that carries Code sessions: `system-openssh` runs the OpenSSH `ssh` program on the device, so connections can use the organization's own SSH setup (for example Kerberos sign-in, including on Windows), and `builtin` uses the app's built-in SSH library. Unset or `auto` keeps the build's default.
* Added a deprecation notice in the Setup window under any managed-configuration setting that is scheduled to stop being accepted, naming the date and what to use instead.
* Added organization-set session retention. `chatSessionRetentionDays`, `coworkSessionRetentionDays`, and `codeSessionRetentionDays` each delete that surface's idle sessions from the device, along with their files, after the set number of days (1 to 3650) without activity; unset deletes nothing. `sessionRetentionHold` suspends all automatic deletion for the users it is set for, as a legal hold. Projects, Spaces, and memory stay, and a Code session's uncommitted work stays on disk.
* Changed app launch to open the home composer on the last-used Chat or Cowork mode instead of always opening Cowork first.
* Changed hooks from organization plugins to also run in Chat, as in Cowork.
* Deprecated an undocumented client-certificate fallback setting that releases from 1.49585.0 on no longer read, since the app now presents TLS client certificates natively. Deployments that still set it keep working unchanged, but their users see an in-app deprecation warning from November 3, 2026, and the setting stops being accepted on November 17, 2026; remove it once every device is on 1.49585.0 or later.
* Improved the connection test against gateways that require a TLS client certificate the device does not have: the result now says the device did not present a certificate the gateway accepts, so the connection could not be tested, instead of reporting the model as rejected.
* Fixed Claude Code's own settings on the device (a user's or project's settings file, or a `managed-settings.json`) being able to turn OpenTelemetry trace export back on after an administrator configured a collector with traces off; with `otlpEndpoint` set, Cowork and Code sessions now export traces only when `otlpTracesEnabled` is `true`.
* Fixed Amazon Bedrock and Google Vertex AI sessions retrying a failed request for several minutes when the AWS or Google Cloud credential on the machine had expired; the request now stops after one retry so the credential can be refreshed.

**Known issue: Cowork on Windows**

2026-09-10

**Resolved September 14, 2026.** Microsoft has released a Windows update that fixes this issue. Install the latest Windows update and restart your PC.

A Windows update released September 8, 2026 (including KB5124008) stops Cowork from reaching your files when it runs on your Windows PC, so tasks fail or the workspace does not start. This affects Cowork on third-party inference deployments and Cowork sessions that run on your computer rather than in the cloud. Cloud sessions and Claude Code, including the Code tab, are not affected. Chat cloud sessions are not affected, but Chat sessions on third-party inference deployments are affected if using advanced file analysis. The cause is a change in Windows, so restarting or reinstalling Claude does not help.

**v1.49585.0**

2026-09-08

**General**

* Changed an invalid "Required organization" device-policy value to block sign-in with a configuration error, shown in the diagnostic report, instead of being ignored.
* Updated the app runtime to Electron 44 (Chromium 152); macOS 13 Ventura or later is now required.
* Fixed chats started from the menu bar or Quick Entry panel opening as an empty page for up to a minute before the reply appeared, and ignoring your instructions from Settings > Instructions for Claude.
* Fixed macOS sometimes showing repeated "bash would like to access data from other apps" prompts after quitting the app with sessions open.
* Fixed scheduled tasks around Mac sleep: a task that ran while the Mac was asleep was sometimes stopped as unresponsive when it woke, tasks missed during sleep sometimes started during a brief background wake and failed (they now start once the Mac is fully awake), and a one-time task occasionally started many sessions at once after wake.

**Code**

* Improved terminal tabs: they now show when a command is still running and ask before closing one that is, and a tab whose shell crashed or was killed stays open with a Restart option instead of closing silently with its output.
* Removed the Git requirement for local sessions that don't use a worktree; on Windows, Git for Windows (Git Bash) is no longer needed to start a session.
* Fixed the Files pane discarding unsaved edits without asking when you closed the pane, expanded another pane, or opened it in a new window; fixed the editor joining lines in files that mix Windows and Unix line endings; and a failed save now says the file couldn't be saved and offers Try again instead of claiming the file changed on disk.
* Fixed the selected model reverting or being refused when you switched models while a session was starting, restarting, or still answering; the session now uses the model you chose, and model changes in SSH and WSL sessions no longer fail with "plugin hooks could not be loaded".
* Added automatic sending for messages held after you hit your 5-hour limit: they now send when the limit resets, and you can still edit, cancel, or send them early.

**Cowork**

* Fixed a conversation started from an artifact, or from an artifact comment's Send to Claude, not using your selected model.
* Fixed a task disappearing from the app while its files stayed on disk when one of them was in use during delete; the task is now kept so the delete can be retried.
* Fixed an issue where the app could quit at launch with a very large number of Cowork tasks.
* Fixed the "Can't reach the Claude API" warning staying on screen until the app was restarted even after the connection had recovered; it now clears on its own.

**3P**

* Added `continuousAccessEvaluation` to the Microsoft 365 entry in `managedMcpServers`: the bundled connector's sign-ins, through the OS sign-in broker as well as the browser, request Continuous Access Evaluation tokens from Microsoft, which can live up to about 28 hours but are revoked within minutes when an administrator revokes sessions or a tenant network policy no longer allows them; set it to `disabled` to keep standard one-hour tokens on every sign-in path. Defaults to `enabled`.
* Added each model's description from the gateway to the model picker for deployments that discover models from the gateway.
* Changed `microsoftAuthBroker`: a new `required` option makes Microsoft 365 sign-in fail when the OS sign-in broker is unavailable instead of falling back to the browser, so the refresh token always stays held by the broker, and removes the token cache an earlier browser sign-in left on disk. Earlier versions treat `required` as `disabled` (browser sign-in only), so set it once every device is on this version or later.
* Changed Claude API, Google Vertex AI, Amazon Bedrock, and Bedrock Mantle deployments that set no custom base URL to no longer suppress Claude Code's experimental features, so tool search is on by default there (on Vertex AI with Claude 4.5 and newer models) and `toolSearchEnabled` is no longer needed to turn it on; gateway and Foundry deployments, and those providers behind a custom base URL, are unchanged.
* Fixed Amazon Bedrock sessions that use IAM Identity Center sign-in showing an internal error or a bare "operation was aborted" message when AWS sign-in could not be reached at session start; the app now says whether IAM Identity Center was unreachable, temporarily unavailable, refused the account or role, or returned an unreadable response, and what to do next.
* Fixed find in page (⌘F) missing matches in messages scrolled out of view.
* Fixed Google Cloud (Vertex AI) sessions sometimes running under the computer's own Google login instead of the credential your organization configured, and the app not asking you to sign in again after your Google session expired.
* Fixed the app refreshing the sign-in token about once a second when an inference gateway answers 403 to the model list request.
* Fixed the built-in Microsoft 365 connector showing Connected before anyone had signed in; its first request in a conversation now offers the sign-in, and a cancelled sign-in no longer hides its tools; the bundled connector also gains a tool that reads Teams channel messages.

**v1.46388.4**

2026-09-05

**General**

* No user-facing changes.

**Code**

* No user-facing changes.

**Cowork**

* No user-facing changes.

**3P**

* No user-facing changes.

**v1.46388.3**

2026-09-04

**General**

* No user-facing changes.

**Code**

* No user-facing changes.

**Cowork**

* Added support for attaching your home folder, Windows Documents, AppData, the macOS Library folder, and whole drives; Claude's own configuration and session data inside them stay off-limits, as do certain credential and shell-startup locations (for example SSH keys, AWS and Google Cloud credentials, and bash, zsh and PowerShell profile files).

**3P**

* No user-facing changes.

**v1.46388.2**

2026-09-04

**General**

* No user-facing changes.

**Code**

* Fixed Code sessions started in a git worktree failing to initialize on Windows.

**Cowork**

* No user-facing changes.

**3P**

* No user-facing changes.

**v1.46388.1**

2026-09-04

**General**

* Removed the "Mark as unread" action for chats.
* Fixed links between artifacts and shared-artifact links clicked inside the app opening in the browser or losing their share key; they now open in place, and a teammate without access sees the request-access screen instead of "not available".
* Fixed memory use on macOS growing steadily while working with files, which could end with the system reporting it had run out of application memory.
* Fixed new messages being queued instead of sent after reopening a chat whose last message had no reply yet.
* Fixed removing a file from the message box after stopping or losing a reply sometimes deleting that file from the message you had already sent, which made "Try again" on it fail.
* Fixed side chat, the slash-command picker, usage insights, and other quick actions failing silently on machines where an organization deploys a Claude Code `managed-mcp.json`.
* Fixed the dictation microphone button disappearing from the chat composer once a message had text, an attached file, or a quoted reply.

**Code**

* Added a queue for messages sent while your 5-hour usage limit is reached: they wait above the composer instead of failing, and you can edit, cancel, or send them when you're ready.
* Added keep-awake while Claude works: the computer no longer idle-sleeps while Claude is working in the Code tab, with a "Keep computer awake while Claude works" setting (and a "Keep awake on battery power" option) under Settings > Claude Code, a "Keep computer awake for this session" item in the session menu, and a one-time notice after a long task.
* Removed the Summary transcript view from the session's Transcript view menu; sessions that had it selected open in the Normal view.
* Fixed Extra high and Max effort on Claude Opus 5 quietly running at High when thinking was turned off in your Claude Code settings; those efforts now run with thinking on for the session.
* Fixed organization-managed settings not loading, and Remote Control not connecting automatically, for some users until they signed out and back in.
* Fixed sessions failing to open: a "Couldn't load this" message now recovers on its own instead of needing a manual reload, sessions no longer show "No messages yet" on Windows hosts that use FSLogix or similar profile containers, and a transcript that can't be read shows the reason with a Retry button.
* Fixed SSH sessions being restarted after some reconnects, which could leave duplicate Claude Code processes on the remote machine, and fixed messages held for an unreachable host: they are retried after an app restart, and when the host comes back needing your password or an unlocked SSH agent the app asks you instead of marking the message "needs you".
* Fixed switching models in a session: a switch refused with a "plugin hooks could not be loaded" error now restarts that session's Claude Code on the model you picked, the model picker no longer shows a model Claude Code refused, and Remote Control sessions no longer offer models the connected Claude Code version can't run.
* Fixed switching models staying blocked for the rest of the session when an organization-managed plugin's marketplace or a plugin hook failed to load.
* Fixed the remembered folder sometimes getting mixed up with a remote machine's path, which made every local session launch fail with "working directory no longer exists".

**Cowork**

* Added automatic re-runs (after 5, 15, and 30 minutes) for a scheduled task that could not reach the model at all, for example right after the computer wakes behind a VPN.
* Fixed Record a skill opening an unresponsive chooser window on Windows.
* Fixed saving a skill Claude proposes in a conversation: a name that matches one of your skills now offers to update that skill instead of failing with "Try again", and when saving is blocked until you sign in again the Save skill button opens the sign-in prompt instead of a generic error.
* Fixed scheduled tasks and other automatic ways of starting a session choosing a model the installed app version can't run, which made every turn fail.
* Fixed the row under the composer (Add folder, permission mode, model) disappearing after switching a session to automatic approvals.

**3P**

* Added `blockReadsOutsideWorkingDirectories`: restricts Code sessions to reading files inside the session folder and `allowedWorkspaceFolders`; file tools refuse reads elsewhere, and sandboxed shell commands lose access to the home directory.
* Added `configRecheckIntervalMinutes`: how often a running app re-checks its managed configuration for changes, from 2 to 30 minutes; unset means 10 minutes, where the app previously checked every 30. A served value applies without a restart, and the key can also be set from device management.
* Added `disableBypassPermissionsMode`: removes bypass permissions mode from Code sessions and Cowork tasks, so Claude always follows the configured permission policy.
* Added `sshClientPath` (beta): the absolute path of the OpenSSH program the app runs for SSH sessions; when unset, the app uses the first `ssh` on the user's PATH.
* Added an Edit button to your most recent message in Cowork and Chat sessions, so you can revise and resend it, and fixed "Restart conversation from here" doing nothing in Chat sessions.
* Added the restart prompt, escalating to a required restart after `relaunchEnforcementHours`, when device-managed configuration (the managed plist, Windows policy registry, or Linux managed-settings file) changes while the app is running; previously only configuration changes served from a customer bootstrap endpoint prompted one.
* (breaking) Changed `relaunchEnforcementHours`: in served configuration the key moved from `bootstrap.relaunchEnforcementHours` to `lifecycle.relaunchEnforcementHours`; this release no longer reads the old path and earlier versions do not read the new one, so move the value under `lifecycle` (the flat-format and device-management key name is unchanged); the key can now also be set from device management; and the default window before a required restart is now 24 hours instead of 1. A device-management profile that sets any app-behavior key takes precedence over a served value for this key, so such a profile should set it too.
* (breaking) Changed how unreadable Claude Code managed settings are handled: if a device's `managed-settings.json` file, a drop-in, the device-management plist, or the Windows policy registry value cannot be parsed, Claude Code now refuses to start and names the source, so sessions on that device will not start until that file or value is fixed or removed; previously they ran without those settings. Check that these sources parse on managed devices before rolling out this version.
* Changed `allowedPluginMarketplaces` entries set to `auto_install` or `required` without a pinned commit SHA (or without `manifestSha256` for a `url` source) to show as available with a configuration warning, instead of being removed from the marketplace list.
* Changed Claude Code's `allowedMcpServers` setting (in its `managed-settings.json`, not the managed-configuration schema) to govern only servers users add themselves: a server from a `managed-mcp.json` file that the allowlist used to filter out now loads, and `deniedMcpServers` is the way to keep it off.
* Fixed chat search returning no results; searching finds chats by title and message content again.
* Fixed deployments without cloud features, or with the Cowork tab turned off, showing controls that could not work there, including Remote Control, automatic pull requests, the Cloud and Slack session filters, Add marketplace, and Cowork slash commands.
* Fixed organization plugins staying installed for users after an administrator removed the plugin's folder from the system `org-plugins` directory.
* Fixed remote MCP connectors whose `headersHelper` mints the credential continuing to fail for up to several minutes after the server rejected an expired credential; the helper now re-runs immediately and the rejected request is retried once.

**v1.44121.4**

2026-09-02

**General**

* No user-facing changes.

**Code**

* No user-facing changes.

**Cowork**

* No user-facing changes.

**3P**

* Added support in Chat for skills from organization-provided plugins, and Chat-only users can now see and manage those plugins under Customize, as in Cowork.
* Fixed advanced file analysis in Chat failing with "Workspace unavailable" for users whose organization enables `chatAdvancedFileAnalysisEnabled` but turns Cowork off with `coworkTabEnabled: false`.
* Fixed managed OAuth connectors showing a connection error instead of prompting to sign in when the app starts without a usable sign-in (expired with no refresh token, or never signed in on this machine), including servers added by URL alone, where Connect could fail instead of opening the sign-in page.
* Fixed organization-configured URL plugin marketplaces failing to install or load plugins with "marketplace entry path does not stay inside the marketplace directory".

**v1.44121.2**

2026-09-02

**General**

* No user-facing changes.

**Code**

* No user-facing changes.

**Cowork**

* Fixed sessions on Windows being unable to run commands or fetch web pages. This reverts the 1.44121.1 fix for sessions failing to start on Windows for accounts with many saved artifacts, scheduled tasks, or connected folders.

**3P**

* No user-facing changes.

**v1.44121.1**

2026-09-02

**General**

* Added Claude to the "Open with" menu for common work files, including spreadsheets, PDFs, Word and PowerPoint documents, text files, and images, on macOS and on Windows (Microsoft Store and MSIX installs).
* Fixed a crash at launch when the app's settings file couldn't be read.
* Fixed a new chat's first message being dropped when you had to sign in again or verify this device; the chat now asks for that step in a dialog over your message.
* Fixed an issue where an invalid settings file could cause all app settings to be reset.
* Fixed Claude not finding files attached in Cowork and Chat, including pasted files and a re-attached file with the same name; attachments that can't be read now say so instead of being dropped silently.
* Fixed scheduled tasks failing with an error after a permission approval.
* Fixed the app reloading endlessly when it keeps crashing right after loading; it now stops and shows what to do next.

**Code**

* Added a Split View submenu to the View menu for opening a new session beside or below the current one, and side panes (diff, terminal, plan, preview, and others) can now open in a window of their own.
* Added Claude Code output styles: an "Output style" submenu in the session menu and a `/output-style` command for viewing and switching styles, a "New style…" option that drafts a custom style from a plain-language description, and a default style setting in Settings › Claude Code.
* Changed the Files pane to open files as tabs beside a collapsible file tree, with single-click preview tabs, multi-select, richer right-click menus, and inline previews for PDF, Word, Excel, and PowerPoint files.
* Fixed `/rewind` appearing undone when returning to a session after navigating away, which could also cause the next message to silently drop recent conversation history.
* Fixed Code sessions repeatedly failing to start after a corrupt Claude Code download on macOS, failing to start on Linux arm64, and SSH and WSL session setup failing on slow connections; the one-time install now shows progress and can fall back to uploading Claude Code from your computer.
* Fixed sessions failing to start on macOS 12 (Monterey).
* Fixed sessions getting stuck on "responding" when a message was queued near the end of a turn.

**Cowork**

* Changed live artifact sharing to follow your organization's Artifacts setting and sharing policies: members no longer see sharing options their organization has turned off, and already-shared artifacts keep Copy link and Unshare.
* Changed updating a skill from a file card or skill proposal to apply in one step with an Undo toast instead of a confirmation dialog; where a confirmation still appears, its Update button is the pre-selected action.
* Changed what happens when web fetch isn't available for your organization: Claude now says so instead of retrying and reporting failed fetches.
* Fixed a crash when previewing an image file that is empty or actually contains text.
* Fixed a message with an attachment that couldn't be read or was too large failing to send over and over with no explanation; Claude now marks the attachment with the problem, says what to do, and offers Retry where it can help.
* Fixed sessions failing to start on Windows for accounts with many saved artifacts, scheduled tasks, or connected folders.
* Fixed sessions that run Claude Code directly on the device failing to start for organizations that set `disableSideloadFlags` in Claude Code's managed settings (`managed-settings.json`, an MDM profile, or the registry); in those sessions Claude Code loads none of the desktop's plugins, so their commands, agents, and hooks are unavailable.
* Fixed the session page reloading after you connect a connector that signs in through the browser.

**3P**

* Added `claudeAiImport.automatic3pImport` (beta): when `true` and `deploymentOrganizationUuid` is set, the app copies this computer's earlier third-party sessions stored before an organization ID was configured into that organization's session store, once per device and in the background, independently of `claudeAiImport.enabled`; a copy interrupted when the app quits resumes on the next launch.
* Added `egressProxyUrl` and `egressProxyPacUrl`: route the app's and the agent's traffic through a corporate HTTP proxy, or let a PAC file choose the proxy per request, instead of following the operating system's proxy settings; on macOS and Windows, Cowork's workspace follows the pinned proxy too. Both keys are read from device management or the local configuration file only, and the PAC file wins when both are set.
* Added `inferenceStreamIdleTimeoutSec`: how many extra seconds (300 to 1800, default 300) Chat, Cowork, and Code sessions wait for model output on a streaming response that is sending only keep-alive pings, for gateways that send keep-alives while the upstream model is silent. Gateway provider only.
* Added a Duplicates step to the import wizard when an imported Project has the same name as one you already have, with the option to merge the imported sessions into your Project and remove the duplicate; the Projects page offers the same merge.
* Added conversation titles to the OpenTelemetry export: a `desktop_session_title_set` event carries each Cowork and Code session's title plus the Claude Code session ID to join on, sent when `otlpDesktopLogLevel` is `info` or lower; the title text is included only when `otlpContentCapture` includes `userPrompts`.
* Added installing and updating plugins from admin-configured marketplaces on devices where Cowork isn't available, from the Code tab or the Cowork tab.
* Added local scheduled tasks to the Code tab, including the `/schedule` command and the Scheduled page, matching what Cowork already offered.
* Added the ability to attach files in SSH Code sessions.
* (breaking) Changed the Usage page cost estimate to require `inferenceModelPricingEnabled`; `inferenceModelPricingMultiplier` and `inferenceModelPricing` now refine the estimate only while it is on and no longer turn it on by themselves.
* Changed `HTTPS_PROXY`, `HTTP_PROXY`, and `NO_PROXY` set in the `env` block of Claude Code's managed settings (`managed-settings.json` or your organization's server-managed Claude Code settings) to apply to Chat, Cowork, and Code sessions even when the computer has a system proxy configured.
* Changed `isClaudeCodeForDesktopEnabled`: when it is `false`, the app no longer starts Code sessions even if asked directly, Preview no longer scans projects for a dev server, and the computer is no longer offered for Remote Control; a Code session requested anyway shows "Code sessions are turned off by your organization" instead of a retry prompt.
* Fixed Bedrock and Bedrock Mantle sessions being cut off by network idle timeouts during long thinking phases on Opus 4.7 and later models.
* Fixed Code tab sessions not prompting to re-authenticate when the deployment's credentials had expired; they now show the same sign-in prompt as Cowork. Also fixed Live Artifact `askClaude()` calls and the Code tab's "Detect dev server" failing on deployments that use SSO, credential helpers, Vertex, or Bedrock SSO.
* Fixed managed MCP connector sign-in staying permanently stuck when the identity provider no longer recognizes the OAuth client the app registered; the app now registers a new client automatically.
* Fixed MCP servers provided by plugins not connecting in Code and Cowork sessions when `managedMcpServers` is configured; in that case, with `isLocalDevMcpEnabled` set to `false`, plugins' remote MCP servers connect and their local (stdio) ones stay blocked.
* Fixed plugins distributed as a zip whose top level is a single component folder (for example `skills/` or `commands/`) installing with no skills, commands, or agents.
* Fixed the `allowedWorkspaceFolders` policy not always being applied to Code sessions over SSH.
* Fixed the Code tab home's usage stats reporting a favorite model, per-model breakdown, and activity from other Claude Code history on the same machine instead of this deployment's own sessions.

**v1.40609.1**

2026-08-30

**General**

* Updated the bundled Claude Code CLI to version 2.1.255.

**Code**

* No user-facing changes.

**Cowork**

* No user-facing changes.

**3P**

* No user-facing changes.

**v1.40609.0**

2026-08-27

**General**

* Fixed Claude sometimes being unable to read or search a page in the built-in browser just after opening it or while it was still loading, and browser screenshots and interactions timing out or stalling on Windows and Linux while the browser pane was closed or another page was selected.
* Fixed the app failing to launch when one of its settings files had become corrupted, and settings files sometimes being left corrupt after an unexpected shutdown or power loss on Windows.
* Fixed the Share dialog: "Keep private" now takes effect immediately, and sharing a chat while offline shows an error instead of waiting indefinitely.
* Fixed typing with an IME (Japanese, Chinese, or Korean): confirming or cancelling a conversion with Enter, Escape, or a digit key no longer sends half-composed text, discards typed drafts, denies tool approvals, rejects plans, or stops Claude's response in Code sessions, and no longer commits or discards text in the browser pane's address field.
* Fixed scheduled tasks that run on this computer occasionally being marked as skipped without running; a run the app fails to pick up is now retried a few minutes later.

**Code**

* Added side-task suggestions in cloud sessions: Claude can suggest follow-up tasks that you start on your machine, in the cloud, or in the same session with one click.
* Added `/resume`: search the Claude Code sessions started from your terminal on this computer and continue one in the app on the same transcript.
* Added a view of the session's MCP servers: type `/mcp` in a local session to see the servers from `.mcp.json`, `~/.claude.json`, plugins, and your claude.ai connectors, with live status and Connect, Reconnect, and Re-authenticate actions.
* Fixed "Import Claude Code CLI sessions" (Help > Troubleshooting): it again finds Code sessions whose sidebar entries were lost after a reinstall or repair, no longer rewrites a session file that a running Claude Code process is still using, and saves a backup of the original transcript when importing removes its thinking blocks.
* Fixed inline plan comments being silently lost when left after a plan was approved; the Plan pane now accepts comments in Plan mode or while Claude is asking you to approve the plan, and says when commenting opens otherwise.
* Fixed SSH sessions losing messages that were waiting to be sent when the remote host became unreachable or the app was quit, updated, or restarted; they are now kept and delivered automatically at the next connection, and Claude Code is restarted on the host when needed.
* Improved SSH session reconnects: high-latency links no longer drop their own connection, a network change mid-stream is noticed within seconds, an unreachable host is no longer re-dialed every few seconds in the background, and the session shows the specific connection error with a Try again button instead of a generic message or an indefinite "Reconnecting…".

**Cowork**

* Fixed files dropped onto the composer together with a folder being discarded; they now attach alongside the folder.
* Fixed shell commands that use plugin or skill file paths failing with "No such file or directory".
* Fixed the app running out of memory after many scheduled task runs.
* Fixed the Cowork readiness check appearing to hang for minutes when a network-redirected profile folder is unreachable, and reporting a computer as unsupported because of an encrypted leftover folder from an uninstalled Claude version.
* Fixed organization plugins failing to install or update on some Windows Store installs.
* Fixed a message that starts with a typed, pasted, or app-filled slash command for one of your enabled skills failing with "Unknown skill" in an existing task; it now sends.

**3P**

* Added `relaunchEnforcementHours` (served configuration only): when a served configuration change needs a restart, it sets how many hours (0 to 336) users may keep running on the previous configuration; at the deadline Claude shows a restart dialog and restarts on its own after 2 minutes of inactivity. Unset means 1 hour.
* Added `sshHostAllowlist` (beta): admins can turn on SSH remote sessions in the Code tab by listing the hosts users may connect to (`["*"]` allows any host). Unset keeps SSH sessions off unless a Claude Code managed-settings file on the device already allows hosts; an explicit `[]` keeps them off even then when the configuration is admin-delivered (device management or trusted remote delivery), while on a self-configured install the device allowlist still applies. Works with a gateway, Claude API key, or Foundry, and with Bedrock and Vertex when they use token-based credentials; file-based credential kinds are refused at session start with a message naming the kind.
* Added an estimated-cost view to the Usage page chart: when the organization has turned on cost estimates, the chart can switch between tokens and estimated cost per day (per week at 90 days), and days with turns that have no estimate show as gaps rather than \$0.
* Added an in-app warning when the organization's configuration uses a deprecated field: each user sees a dismissible notice from September 10, 2026 and once more in the 24 hours before the field stops being accepted, with a Details dialog naming each field, its replacement, the cut-off date and what changes then, plus a Copy report button that puts a plain-text summary for administrators on the clipboard. The new `disableConfigDeprecationWarnings` key hides the first showing; the final 24-hour reminder still appears. The warning also appears on standard deployments whose device-management profile uses one of these fields.
* Added Anthropic's Cowork and Claude Code plugin marketplaces as prefilled entries in the Setup window's `allowedPluginMarketplaces` Add menu.
* (breaking) Deprecated a set of older managed-configuration spellings, each accepted until October 7, 2026, 12:00 PM Pacific Time, with an in-app warning from September 10, 2026: `inferenceGatewayHeaders` (use `inferenceCustomHeaders`), `trustBootstrapLocalExec` (use `trustBootstrapDelivery`), `enduserAttribution` (use `endUserAttribution`), `inferenceGatewayAuthScheme` values `sso` (use `inferenceCredentialKind: "interactive"`) and `auto` (remove the key; `bearer` is the default), `isDxtEnabled` (use `isDesktopExtensionEnabled`) and `isDxtSignatureRequired` (use `isDesktopExtensionSignatureRequired`), header maps written as strings or lists in `inferenceCustomHeaders`, `otlpHeaders`, `otlpResourceAttributes` and `bootstrapHeaders` (use a JSON object), the `orgPluginSettings` record form (use the array form), the `ask-session` tool-permission value in `builtinToolPolicy`, `managedMcpServers[].toolPolicy` and `orgPluginSettings[].tools[].permission` (use `ask`), and in `managedMcpServers` entries the `scopes` list (use `scope`), `transport: "builtin"` (remove it), `authorityHost` (use `azureCloud: "us-gov-high"` for a GCC High tenant), `source` (remove it), `oauth` written as a number or string (use `true` or an `oauth` object), `oauth.scopes` or a list-valued `oauth.scope` (use `oauth.scope` as one space-separated string), and entries other than a built-in server with no `transport` (add `transport: "http"`, `"sse"` or `"stdio"`; a built-in Microsoft 365 or GitHub entry takes no `transport`). After the cut-off a renamed key's old name falls back to its fail-closed value or default, and an invalid `managedMcpServers` or `orgPluginSettings` entry makes that connector or tool policy unavailable until it is rewritten.
* Changed `inferenceVertexProjectId` and `inferenceVertexWorkforceUserProject`: a value delivered by a bootstrap URL the user configured themselves (in Settings or a local configuration file) now asks that user to approve it before it takes effect, and declining quits the app. Because the project ID is required, each such Vertex install prompts once after updating. Values delivered through device management, or by a bootstrap URL that device management set or that `trustBootstrapDelivery: true` covers, are unchanged and never prompt. Both keys must now match the Google Cloud project format.
* Changed `toolSearchEnabled` on gateway deployments to enable tool search alone; other experimental Claude Code betas stay suppressed.
* Changed how a managed-configuration value the app cannot read is handled: it now engages the restriction it belongs to instead of being ignored. Restriction keys such as `disabledBuiltinTools`, `builtinToolPolicy`, `coworkTabEnabled` and `disableBundledSkills` fall back to their restrictive value, an unreadable `managedMcpServers` keeps Code sessions restricted to managed MCP servers, an unreadable `isDesktopExtensionEnabled` or `isDesktopExtensionSignatureRequired` disables extensions or requires signed extensions, and a tool-permission value the app does not recognize is applied as the most restrictive setting (`ask` for a built-in tool, `blocked` for a plugin-delivered tool) and reported as a configuration error. `allowedPluginMarketplaces`, the built-in GitHub MCP preset and `otlpTracesEnabled` are no longer marked Beta.
* Changed the Setup window's configuration exports and the published bootstrap JSON schema to write `orgPluginSettings` in its array form; the app still accepts the older record form until October 7, 2026. Desktop versions before 1.15200.0 read only the record form and do not enforce plugin tool locks given the array, so update the fleet past 1.15200.0 before deploying an exported configuration that uses it.
* Changed the Vertex AI credential kind for Google sign-in to `inferenceCredentialKind: "interactive"`, matching other providers; `oauth` keeps working until October 7, 2026 (12:00 PM Pacific Time). If you deliver configuration as nested JSON (a self-hosted bootstrap server or a Setup JSON export), keep `oauth` until the whole fleet is on this release or later, because an older desktop drops the Google client ID from a nested `interactive` credential and Vertex sign-in stops working; flat MDM keys, .mobileconfig and .reg files are unaffected. Until October 7, 2026 a Vertex configuration that sets `interactive` together with `inferenceVertexWorkforceAudience` and no `inferenceVertexOAuthClientId` is still read as Workforce Identity; after that it means Google sign-in, so set `workforce` explicitly if that is the intent.
* Improved Cowork reliability when the workspace is slow to start or has been idle, and made switching back to a recently opened Code tab session faster.
* Fixed importing sessions from a previous Claude Desktop install: imported Cowork sessions keep their Project and its `~/Claude/Projects/<Name>` folder instead of getting a new empty one, an interrupted import now appears in Import history and its sessions are no longer imported twice on the next run, and the import wizard no longer re-creates a Project you had deleted (an imported Project that duplicates an existing name gets a "(1)" suffix).
* Fixed the Code tab's plugin directory and Customize > Plugins not listing plugins from marketplaces configured with `allowedPluginMarketplaces`; an admin-configured marketplace is now managed as the organization's in both tabs.

**v1.37937.3**

2026-08-26

**General**

* No user-facing changes.

**Code**

* No user-facing changes.

**Cowork**

* No user-facing changes.

**3P**

* No user-facing changes.

**v1.37937.2**

2026-08-26

**General**

* No user-facing changes.

**Code**

* No user-facing changes.

**Cowork**

* No user-facing changes.

**3P**

* No user-facing changes.

**v1.37937.1**

2026-08-25

**General**

* Updated the bundled Claude Code CLI to version 2.1.246.

**Code**

* Fixed remote MCP servers never recovering after a dropped connection; they now reconnect automatically or report as failed.
* Fixed signing in to some MCP servers, such as Linear, failing with an "Invalid redirect URI" error.

**Cowork**

* No user-facing changes.

**3P**

* Added support for the `inferenceModelPricing` rates and the `inferenceModelPricingMultiplier` discount in the Usage page's cost estimate; in 1.37937.0 the estimate always used Anthropic list price.

**v1.37937.0**

2026-08-25

**General**

* Added support for legacy Word .doc files, which now open like .docx, and Excel .xlsx and .xls spreadsheets, which now attach as text where they used to be refused.
* Removed sharing of chat artifacts for members of organizations whose admin has turned Artifacts off; links already shared keep working.
* Fixed chat refusing new messages after the weekly Cowork limit was used up.
* Fixed scheduled tasks set to run on both a day of the month and a weekday (for example "the 1st and every Monday") only running when the two coincided; they now run on either day, as their schedule description says.
* Fixed several chat reliability issues: queued messages could disappear or send on their own, a send retried during a service overload could add repeated copies of a message, reopening a chat before the reply arrived could show a false "message wasn't sent" error, and a single failed response could show two error messages.
* Fixed the app sometimes signing you out right after an automatic update.

**Code**

* Improved SSH session reliability: fixed connections failing when the configured identity file is a public key (common with 1Password setups), messages sent while the host reconnects are delivered once it is back, a Claude Code upload to the host now rides out a brief network pause, idle sessions no longer show a false "Lost connection" card, reconnecting can ask for a password or one-time code when needed, and a reconnect no longer reports lost output unless it truly could not be recovered.
* Fixed all saved SSH connections disappearing when one stored connection entry was invalid.
* Fixed background cleanup of old session worktrees on Windows sometimes also deleting the contents of folders that NTFS junctions inside the worktree pointed to, such as the main checkout's `node_modules`.
* Fixed removing a claude.ai import run resetting uncommitted work in a session you had started from that import; the session's files are now kept on disk.
* Fixed sessions failing to start for organizations using the `disableSideloadFlags` setting in Claude Code's `managed-settings.json`; sessions now start without the desktop's bundled skills and plugins instead.
* Fixed very high memory use, and a blank or unresponsive window, when opening or reconnecting sessions with very large transcripts or many subagents.

**Cowork**

* Added dictation in the Claude in Chrome side panel; allow the microphone once in the extension's settings.
* Fixed "upload failed" errors when staging Google Drive and other cloud-synced files that are not downloaded on your Mac yet; they now download automatically, and clearer messages explain when the sync app needs to be started.
* Fixed a Rename, Delete, or Move dialog left open in a task's header staying open when you switched to another task and acting on the task you switched to; it now closes on switch.
* Fixed only the last file staying attached when several files opened with Claude each needed confirmation.
* Fixed restored Cowork tabs showing a "Try again" error when the app restarted before sessions finished loading, such as right after an update.
* Fixed the tasks and files panel staying open as an empty pane after a restart.

**3P**

* Added `mcpToolTimeoutSec`, which sets how long an MCP tool call may run before it times out. Defaults to 180 seconds.
* Added `organizationInstructions`: organization-wide instructions appended to Claude's system prompt in Chat, Cowork, and Code sessions (up to 3,000 characters); settable via device management, a local configuration file, or the bootstrap response. They are guidance the model follows, not an enforced control.
* Added `skipWebFetchPreflight`. When enabled, Code sessions no longer contact api.anthropic.com before fetching a web page, which fixes page fetches failing on networks that block that host. Off by default.
* Added `userPluginMarketplacesEnabled` and `userPluginUploadsEnabled`, which control whether members can add their own plugin marketplaces and upload their own plugins; when off, the add options are hidden and adds are refused. Unset keys change nothing.
* Added Code tab features already available in the standard app: the Files panel with Show in Files, emoji autocomplete and inline prompt suggestions in the composer, interactive MCP app widgets in the conversation, and letting Claude read output from the integrated terminal panel.
* Added cost estimates to the Usage page: `inferenceModelPricingEnabled` shows an estimated cost alongside token counts, priced at Anthropic list price; `inferenceModelPricing` supplies per-model rates and `inferenceModelPricingMultiplier` scales every estimate (a number between 0 and 1). The two rate keys take effect from 1.37937.1; in 1.37937.0 estimates use list price. Off by default.
* Added suggestions for plugins and skills from your organization's own library in chat.
* Added support for plugin marketplace credential helpers that return a username or `authtype=Bearer`, so marketplaces hosted on Bitbucket Data Center or behind GitLab deploy tokens can authenticate.
* Added the `disableDesktopLocalSessions` setting to Claude Code's `managed-settings.json`, which turns off Code sessions that run on the device itself so the Code tab offers only remote environments such as SSH; the environment menu shows Local greyed out with a "Disabled by your organization" explanation.
* Changed `allowedPluginMarketplaces` (beta): a `url` marketplace hosted on the bootstrap server's own origin can now use `credentialKind: "inferenceCredential"` and is fetched with the same sign-in the app already uses for its bootstrap configuration.
* Changed `builtinToolPolicy` to accept argument-scoped Claude Code permission rules such as `Bash(curl *)` in addition to bare tool names; `WebSearch` and `WebFetch` entries stay bare tool names, and entries that are not usable rules are rejected with a configuration error.
* Changed gateway device-code sign-in to show the signed-in account's email, when the gateway returns one, instead of the computer's login name.
* Changed the Code tab's file pane and git panel to follow the administrator's `allowedWorkspaceFolders` setting.
* Fixed Bedrock sessions behind a proxy that strips the response content type silently re-running every request without streaming, which billed each request twice.
* Fixed Cowork scheduled tasks running on the 200K-context model when the 1M-context row or "Default model" was selected in the task form; the form now labels the 1M row.
* Fixed the built-in Microsoft 365 connector publishing an invalid schema for updating a calendar event's end time.
* Fixed the Microsoft 365 local connector on Windows failing for users with more than one Microsoft work account on the PC. The Reconnect card now opens the Windows account picker and the chosen account is remembered; users of this connector will be asked to reconnect once after this update.
* Fixed the model picker showing a duplicate, mislabeled 1M-context row when `inferenceModels` lists a model both with and without the `[1m]` suffix.

**v1.34493.1**

2026-08-21

**General**

* No user-facing changes.

**Code**

* No user-facing changes.

**Cowork**

* No user-facing changes.

**3P**

* Fixed prompt caching not being applied in sessions that use an inference gateway or custom endpoint.

**v1.34493.0**

2026-08-20

**General**

* Fixed a startup freeze on Macs that keep applications in iCloud Drive with Optimize Mac Storage turned on.
* Fixed scheduled task problems: "every N days/months" schedules ran on the wrong days (existing tasks move to the correct days on their next run), re-enabling a task or editing its schedule immediately started a catch-up run for a time slot that passed while it was off, and manually run tasks sometimes did not record when they last ran.
* Fixed the app crashing when signing in with Touch ID on macOS; Touch ID passkey sign-in is temporarily unavailable.
* Fixed the app quitting on macOS when the disk was full or when stopping dictation.

**Code**

* Fixed archiving an SSH session discarding uncommitted or unmerged work in its remote worktree; the worktree is now kept, and unarchiving recreates it if it is missing so the session can pick up where it left off.
* Fixed session history no longer updating or appearing lost on macOS for sessions in folders whose names contain accented, Korean, or Japanese characters.
* Fixed sessions you hadn't opened for 30 days or more losing their conversation history even though the app was in regular use.
* Fixed SSH connections on slow or unstable networks failing on the first attempt and needing a manual retry.
* Fixed SSH sessions losing a task that was still running when the app reconnected after an app update.
* Fixed the side chat answering once and then failing with an authentication error for the rest of a long session.

**Cowork**

* Fixed conversations failing to open when a message contained a very long run of bracketed text, a very long line starting with an unclosed `[`, or a very long run of `>` characters.
* Fixed message ratings and "Send feedback" links sometimes appearing when your organization has product feedback turned off.
* Fixed sessions failing to start on managed Macs where the app's temporary directory is not writable.

**3P**

* Changed gateway device-code sign-in to refresh silently when the gateway also issues a refresh token, instead of prompting you to sign in again each time the access token expires.
* Fixed an ended gateway device-code sign-in going unnoticed while the app was idle; the app now notices at its next periodic configuration check or shortly after the computer wakes from sleep and asks you to sign in again, and the Setup window says "Session expired" instead of "Denied".
* Fixed Cowork file previews showing "Preview unavailable" until the app was restarted once a preview pane had been closed for a few minutes.

**v1.32885.1**

2026-08-18

**General**

* Added message queueing during Research: a message sent while a Research run is in progress is queued and sent when the report is ready.
* Fixed 1Password credential requests failing when Claude in Chrome is signed in from more than one browser profile.
* Fixed a crash on Windows when installing an update while a background update check was still running, and fixed update installs repeatedly failing after a newer update replaced one already staged.
* Fixed a message sent immediately after stopping a reply sometimes being put back into the input box instead of sending.
* Fixed reloading or reopening a temporary chat rebuilding the page a moment after it loads, which could discard text typed early.
* Fixed the computer-use permission prompts in Cowork and Claude Code sessions accepting a keyboard shortcut aimed at the message box or another surface, and added a brief delay so a send keystroke that lands just as the prompt appears cannot approve it.

**Code**

* Fixed automatic continuation after a rate limit firing into the imported-session confirmation prompt or a stale sign-in state, and it now waits out the server's limit reset and sends a clearer continuation message.
* Fixed inline bash commands being silently captured as input by a previous command still waiting for a response, such as an interactive login; a stuck command is now noted in the transcript and cleared before the next command runs.
* Fixed messages sent from one session to another sometimes being silently dropped, which left the sending session showing a thinking state for many minutes.
* Fixed slow session starts for people with MCP servers configured in `~/.claude.json`.
* Fixed the Code tab wrongly asking you to install Git on Macs that have Apple's Command Line Tools but not Xcode.
* Fixed worktree sessions failing with a "path contains control characters" error when a `WorktreeCreate` hook prints status output before the path.

**Cowork**

* Fixed an occasional "Something went wrong" error when a session's question card from Claude changed to a new set of questions.
* Fixed Claude sometimes reporting a file as saved when it had been written to a temporary location you could not open.
* Fixed Cowork failing to start on Intel Macs.

**3P**

* Added `bootstrapHeaders` and `bootstrapHeadersHelper` for authenticating the bootstrap configuration fetch with a service-account credential, the supported replacement for embedding `user:password@` in `bootstrapUrl` (rejected since 1.32352.0): `bootstrapHeaders` is a set of static headers sent on every fetch, and `bootstrapHeadersHelper` is the absolute path of an executable that prints headers as JSON, for a rotating token; helper output is merged over the static headers. When either is set and no `bootstrapOidc` provider is configured, the headers count as sufficient authentication for the fetch and no per-user sign-in is required for it; a per-user sign-in bearer, when also present, still wins on `Authorization`. Header values are masked in diagnostics, and both keys are accepted only from device management or a local configuration file.
* Added the option to sign in to claude.ai directly from the import wizard to fetch your data export, with no manual zip download needed.
* Changed new Cowork sessions to store Claude Code transcripts under a short fixed folder name, now that the bundled Claude Code (2.1.234) supports it, further shortening file paths on Windows; existing sessions are unchanged.
* Changed organization plugin delivery: when the organization plugins endpoint is removed from your configuration, the plugins it had installed are removed from members' devices, as already happens for a removed plugin marketplace.
* Fixed admin-configured plugin marketplaces and organization plugins not re-syncing until the next periodic refresh after signing in or after a delayed configuration fetch applied.

**v1.32352.1**

2026-08-18

**General**

* Fixed a rare Windows startup failure where the first window could fail to initialize on a fresh install.

**Code**

* No user-facing changes.

**Cowork**

* No user-facing changes.

**3P**

* No user-facing changes.

**v1.32352.0**

2026-08-17

**General**

* Fixed Windows updates sometimes leaving the app half installed, with later updates failing too.
* Fixed the app staying on "Couldn't connect to Claude" when a network proxy blocked its first connection; it now keeps retrying for a few minutes and again when you return to the window.
* Fixed the composer staying disabled after a usage-limit notice when your organization has extra usage turned off or not set up; sending works again once your admin turns it on.
* Fixed settings and connector links in chat doing nothing, or opening your web browser, when clicked in the app; they now open the app's own settings.
* Fixed text typed on the new chat page sometimes disappearing when turning on incognito.
* Fixed the chat showing an error screen instead of the conversation when Claude created or linked a file whose name contains a percent sign.

**Code**

* Changed auto-continue after the 5-hour usage limit to be on by default: sessions left open resume when the limit resets. Uncheck "Auto-continue when limits reset" in the limit banner to turn it off for your account.
* Fixed sessions sometimes hanging after resume, either showing "The session stopped responding" after the first message or never starting when a file system or MCP server stalled.
* Fixed undo (Cmd+Z, or Ctrl+Z on Windows and Linux) in the message composer sometimes failing with an error and then no longer working.
* Fixed a brand-new cloud session losing its first message when you navigated away within a few seconds of sending it.
* Fixed sessions started right after the app opened sometimes running in a more permissive mode than your saved permission mode.
* Fixed Remote Control sessions staying stuck at "connecting" after you completed the sign-in or device-check prompt, and file links not opening when the session was viewed from another computer.

**Cowork**

* Removed the "Allow all browser actions" option from Claude in Chrome permission cards; allow each website instead. The switch in Settings is unchanged.
* Fixed the workspace startup error suggesting a restart or reinstall when the computer was low on disk space; it now asks you to free up space and retry.
* Fixed a tool call hanging for a full minute when its local MCP server crashed mid-call; it now fails right away.
* Fixed computer use on macOS refusing every click after you had taken a screenshot or while a screen recording was running.
* Fixed the approval mode still showing "Skip all approvals" when your organization's policy had blocked it; switching back to "Manually approve" now asks again before Claude fetches web pages it visited while approvals were off.
* Fixed the activity panel button doing nothing while a file was open beside the chat; it now closes the file and shows the panel.

**3P**

* **Breaking:** Managed-config URL settings now reject values that embed credentials (`https://user:password@host…`). Configurations that relied on this fail to load until the credentials are removed; use `bootstrapHeaders` / `bootstrapHeadersHelper` (available from 1.32885.1) to send authentication instead.
* Added `claudeAiImport.exportEnabled`. With it and `claudeAiImport.enabled` both `true`, users can export this computer's chats, Cowork tasks, and Code sessions from Settings > Import & export as a zip that another install can import. Off by default.
* Added a `url` source for `allowedPluginMarketplaces` (beta): a hosted `marketplace.json` that delivers plugins as zip archives over HTTPS, with no git on the device. Set `manifestSha256` to pin the exact manifest; it is required for automatically installed plugins.
* Added `inferenceCredential` as a `credentialKind` for `allowedPluginMarketplaces` (beta): a `url` marketplace hosted on your inference gateway is fetched with the same credential the app already uses for inference.
* Changed `coworkEgressAllowedHosts`: a `:port` suffix now also applies to shell commands and package installs in Cowork sessions, which previously could not reach a port-scoped host at all.
* Changed settings from a locally configured (not device-managed) bootstrap URL that need user approval to apply all or nothing: nothing takes effect until the user chooses Allow; Quit closes the app and asks again next launch.
* Changed a served configuration with an invalid connection value to report that field by name and keep the organization's other settings in force; a non-Anthropic model entry is now skipped with a warning instead of invalidating the whole configuration.
* Changed admin-configured plugin marketplaces (`allowedPluginMarketplaces`, beta), including automatically installed and required plugins, to apply to Code sessions as well as Cowork.
* Changed new Cowork sessions to use much shorter folder names on disk so file paths are less likely to exceed Windows path-length limits; existing sessions keep their folders, and tooling that matches the `local_` prefix should also match the new names.
* Fixed Settings > Import & export saying import isn't enabled on deployments that provision the sign-in import without setting `claudeAiImport.enabled`; that key now governs only file and earlier-session import, the import prompt, and session export.
* Fixed the Setup window accepting a mis-typed inference region, Azure AI Foundry resource name, blank Vertex AI project ID, or non-Anthropic model ID that was only rejected later on the device; these are now flagged before saving.
* Fixed imported project instructions arriving as a loose file instead of the project's editable Instructions; they are now shown for review on the project page and apply once you accept them.

**v1.30096.5**

2026-08-14

**General**

* No user-facing changes.

**Code**

* No user-facing changes.

**Cowork**

* No user-facing changes.

**3P**

* No user-facing changes.

**v1.30096.1**

2026-08-13

**General**

* Fixed Find (Cmd+F) doing nothing the first time it was pressed after launch.
* Fixed right-to-left text in the composer scrambling around embedded left-to-right words; code blocks stay left-to-right.
* Fixed the Artifacts entry missing from the sidebar on Windows machines that can't run local Cowork; it now opens the Artifacts gallery.
* Fixed macOS asking for notification permission as soon as the app launched, instead of when the first notification is about to appear.
* Fixed the app crashing at launch, or on a system theme change, on some Linux installs (most often repackaged builds); it now falls back to a default tray icon.

**Code**

* Added Rewind to cloud sessions (message menu, Esc Esc, or `/rewind`), and fixed rewound-away messages reappearing when a rewound cloud or Remote Control session was reopened.
* Fixed an interrupted Claude Code download (for example, after a crash or power loss mid-install) leaving Code sessions on that computer unable to start, most often on Windows.
* Fixed an unanswered permission or plan-approval prompt in a cloud session sometimes being treated as approved after the session's environment disconnected.
* Fixed cloud sessions marked as needing input sometimes opening without the question or approval prompt.
* Fixed Remote Control sessions sometimes never connecting when opened while idle, staying off your other devices after a stop or interruption until turned back on by hand, and looking idle instead of reporting that the host computer is offline.
* Fixed copy and paste problems: transcript text pasted into rich-text apps lost the spaces around inline code, bold, and italics and mangled code blocks, and Cmd+C after selecting text in the Plan view copied nothing.

**Cowork**

* Fixed the earlier conversation being discarded when you chose Go back after a failed task resume, or edited a message right after the app restarted.
* Fixed memory saves failing when the Claude Code `managed-settings.json` policy sets `allowManagedPermissionRulesOnly`.
* Fixed Cowork on Windows failing on every launch with "VM service not running" after its background service had stopped; the service is now restarted automatically, and otherwise the error explains that restarting the computer restores it.
* Fixed Cowork sometimes pulling you back to the bottom of a task after you had scrolled up, for example when a sub-agent step finished.

**3P**

* Added `otlpAuthMode` and `otlpHeadersHelper`, two ways to authenticate telemetry exports without static `otlpHeaders`: set `otlpAuthMode` to `inference-credential` to reuse the signed-in user's inference token, or point `otlpHeadersHelper` at an executable that prints the collector headers as JSON.
* Added an optional `inferenceGatewayOidc.resource` subfield that sends an RFC 8707 resource indicator on gateway sign-in and token refresh, for identity providers that audience-restrict access tokens.
* Changed `inferenceBedrockBaseUrl` and `inferenceVertexBaseUrl`: only affects users who entered the bootstrap server URL themselves (in Settings or a local config file). Those users are now asked once to allow a Bedrock or Vertex endpoint that server delivers before it takes effect, the same prompt `inferenceGatewayBaseUrl` already shows. Managed deployments (bootstrap URL set by device management, or `trustBootstrapDelivery: true`) see no change.
* Changed `claudeAiImport`: an imported session now asks the user to confirm once (Trust and resume) before Claude continues it for the first time; this also applies to sessions imported before this update.
* Fixed a single malformed `allowedPluginMarketplaces` (beta) entry disabling every configured marketplace; the entry is now skipped and reported.
* Fixed sending messages failing when a bootstrap server turned Cowork off (`coworkTabEnabled` set to `false`); the home screen now opens directly into Chat.
* Fixed OpenTelemetry exports being rejected when the configured gateway also serves as the telemetry collector endpoint.

**v1.28929.0**

2026-08-11

**General**

* Added the standard macOS full-screen keyboard shortcut, with an Enter Full Screen and Exit Full Screen item in the View menu.
* Fixed a startup error on some Linux systems, most often repackaged or containerized installs, that left the app without a tray icon and recurred on every system theme change.
* Fixed commands in the built-in terminal failing with error -1743 when controlling other apps on macOS, instead of showing the Automation permission prompt.
* Fixed sign-in on macOS repeatedly failing with "Failed to login, it may have been cancelled"; Claude now opens the sign-in page in your default browser when the system sign-in sheet is unavailable.
* Fixed some Windows installs (MSIX packages and enterprise-managed roaming profiles) failing to save chat history, settings, and scheduled tasks, and Cowork failing to start with "Download failed" after an app update.
* Fixed the app's memory use growing without bound during long-running sessions.

**Code**

* Removed the ability for scheduled-task runs and other unattended sessions to start dev servers in the Browser preview; other sessions now approve each distinct dev server command once rather than on every start.
* Fixed app settings, and the app's record of session worktrees, being discarded when those files had been re-saved with a UTF-8 byte-order mark by an external editor.
* Fixed forked sessions starting from the original base branch instead of the parent session's current branch.
* Fixed importing Claude Code CLI sessions changing the order of existing sessions in `claude --resume`.
* Fixed sessions failing to resume, reporting their conversation history as missing, after Claude had moved the session into a worktree.
* Fixed file uploads through Claude in Chrome from a Code session failing with "Invalid arguments for tool file_upload".

**Cowork**

* Fixed a follow-up message sent while Claude was still writing a reply sometimes being dropped, with the reply cut off.

**3P**

* Added history import. When `claudeAiImport.enabled` is `true`, users can bring a Claude.ai data export, Cowork, Code, and Chat sessions from other Claude installs on the same computer or from an app data folder they choose, and terminal Claude Code sessions into the app from Settings > Import. `claudeAiImport.bannerBehavior` controls an optional banner on new tasks that offers it: `off` (default), `detect` (only when earlier sessions are found on the computer), or `show` (everyone, until dismissed or imported).
* Added `modelPrefer1mContext`. When `true`, a user who has not yet chosen a model starts on the 1M-context variant of the default model whenever the deployment marks or reports that model as 1M-capable, including auto-discovered models. Saved selections are never changed. Defaults to `false`.
* Added the gateway address, `inferenceGatewayBaseUrl`, to the one-time bootstrap consent prompt. When a bootstrap server delivers it and the bootstrap URL was not set through device management, each user is asked once at launch to allow the address, and again if it later changes; the app does not connect to the gateway until they choose Allow. Existing installs prompt the first time they start this version. Set `trustBootstrapDelivery` to `true` in your device-management profile or local configuration file to accept it for everyone in advance.
* Changed the Code tab to be hidden entirely, rather than shown greyed out, when an administrator has disabled Code.
* Fixed a session opened in a new window on Windows having no title bar, window controls, or drag area.
* Fixed stored sign-ins being lost when the system keychain was temporarily locked.
* Fixed the Chat tab ignoring `toolSearchEnabled`, which sent every connector's tool definitions with each request and could exceed the context window when many connectors were configured; Chat now loads them on demand when the key is `true`, as Cowork and Code do.
* Fixed the credential-expired notice and the session error banners in Cowork and Code offering no way to sign in again when the credential comes from a helper script (`inferenceCredentialHelper`); they now show "Sign in again", which re-runs the helper.
* Fixed the model picker reverting to the standard-context variant in new sessions, after relaunch, and when switching between Chat and Cowork once the 1M-context variant had been chosen.

**v1.26832.0**

2026-08-06

**General**

* Added a "Start a new project" option to the "Add to project" menu, which opens the create-project dialog.
* Added Esc as a way to end voice mode in the chat composer.
* Added the ability to add suggested skills in local sessions, and plugins from your personal marketplaces, directly from their suggestion cards.
* Fixed Claude Desktop on Linux entering a crash-and-relaunch loop that consumed heavy processor time when automatic session restore ran into persistent graphics failures.
* Fixed starting a chat inside a project showing a blank screen until the response finished, and leaving the chat without its project name or title.
* Fixed the scheduled-task prompt editor not being announced to screen readers as a labeled multiline text box.

**Code**

* Added session-window restore: Claude Code session windows that were open when you quit now reopen the next time you launch the app.
* Changed permission-mode picks so they apply to the folder where you made them instead of becoming a machine-wide default.
* Removed the "Always allow" option when approving dev server starts in the Browser preview; each new server start now asks, and a server that has crashed asks again instead of restarting silently.
* Fixed "Try again" on session-error cards sometimes doing nothing, and a failed send's retry card and prompt text now survive an app relaunch.
* Fixed leftover session workspaces building up on disk until new sessions could fail with a disk-space error.
* Fixed repository pickers in project settings and scheduled tasks timing out or omitting repositories in large organizations; they now load quickly, can search every repository, and can load more results.

**Cowork**

* Added a ⋮ menu to scheduled tasks in the sidebar, including Mark as unread for the latest run.
* Added a confirmation before a link in a live artifact opens in your browser, with a per-site "Don't ask again" option.

**3P**

* Added `updateViaUpdatesHost`. Set it to `true` to read the update feed from `releases.claude.com`, a host that serves only the desktop update check and carries no model API, so networks that block `api.anthropic.com` can still receive updates. Installer downloads continue to come from `downloads.claude.ai`. Defaults to `false`.
* Added an access mode to each `allowedWorkspaceFolders` entry. Set `mode` to `ro` to let Claude read and search a folder without changing it: in Cowork, writes are blocked and Claude is directed to put modified copies in the session outputs folder. In the Code tab this covers Claude's file tools only; Bash in the Code tab and SSH sessions do not yet enforce it. Entries without `mode` stay read-write, so existing configurations are unchanged.
* Added optional `:port` suffixes to `coworkEgressAllowedHosts` entries, for example `internal.corp.com:8443` or `*.corp.com:8443`, restricting that entry to the named port. This applies to the sandbox's web fetch now, and to shell egress once the updated virtual machine image ships; on the Code tab, a port-scoped entry is treated as its bare host (any port). Entries without a port keep allowing any port, and an invalid entry is dropped on its own with a warning in the logs.
* Added settings that decide where users sign in for inference to the one-time bootstrap consent prompt: the Azure AI Foundry Entra tenant and client, Bedrock IAM Identity Center, the Vertex OAuth client and workforce identity, and gateway OIDC. Set `trustBootstrapDelivery` to `true` in your device-management profile to accept these for everyone in advance.
* Added the merged Chat and Cowork home as the default. The "New" button starts a chat or a task from one composer, and the sidebar shows Home, which lists chats and tasks together, alongside Code.
* Changed the `trustBootstrapLocalExec` key name to `trustBootstrapDelivery`, reflecting that it now covers sign-in targets as well as helper scripts and connectors. The previous name continues to work in existing profiles.
* Fixed chats started inside a Project not picking up the Project's Instructions and Context links, including reading the files linked there.
* Fixed Code sessions on a custom gateway endpoint ending with an idle-timeout error while the gateway was still sending keep-alive responses.
* Fixed Code tab sessions on gateway and direct API key deployments still sending nonessential traffic to `api.anthropic.com` after an administrator turned off nonessential telemetry.
* Fixed model selections provided by your deployment being overridden by an out-of-date Claude Code `managed-settings.json` left on the device.
* Fixed the published `bootstrap-config-v2.schema.json` describing flat keys instead of the nested shape the app's own configuration export uses.

**v1.25927.0**

2026-08-04

**General**

* Added a chevron next to the composer's microphone button that switches between dictation and voice mode and keeps your choice; clicking the microphone now starts dictation right away.
* Fixed `⌘K` (or `Ctrl+K` on Windows and Linux) search missing results from tool output and archived sessions.
* Fixed a crash on macOS during passkey and Touch ID prompts when the system language is German, Spanish, French, Hindi, Indonesian, Italian, Japanese, or Korean.
* Fixed automatic and menu-triggered update restarts interrupting an in-progress Claude Code or Cowork task.
* Fixed the app being left with no usable window: a failure during startup now shows an error dialog and records the details to a file, and a window the system shut down under low memory reloads instead of staying blank.

**Code**

* Added automatic resume for sessions interrupted when your computer goes to sleep. A banner with a manual Continue button appears only when resuming isn't safe, and you can continue the session in the cloud instead.
* Added capture and annotation for the page the Browser pane is showing, including external sites, so you can mark up what you see and attach the image to chat.
* Fixed a crash while using the in-app browser on pages with heavy console or network activity.
* Fixed messages sent while Claude was working disappearing from a session after it was reloaded from disk.
* Fixed sessions sometimes becoming permanently unopenable, showing "No messages yet" while their conversation history was still on disk.
* Fixed starting a session and swapping repositories stalling in organizations with very large repository lists: the pickers now load repositories page by page, find the rest as you type, say when more are available by searching, and report a failed search instead of showing empty results.

**Cowork**

* Added pasted and attached images to the session's uploads folder, so Claude can open and edit the actual file.
* Fixed "Allow for this task" not appearing for connector tools when your organization has turned off persistent "Always allow".
* Fixed documents showing an internal file id instead of their title, including in export filenames and approval prompts.
* Fixed long-running workspace shell commands, such as large database queries, being cut off too early.
* Fixed scheduled task problems: a cron expression using `7` for Sunday never ran, stalled runs kept running in the background until the app was restarted, and "Allow for all scheduled runs" appeared on prompts where the choice could not be saved, so the task asked again on every run.

**3P**

* Added Projects for organizing Chat conversations: create a project, start a chat inside it, or move existing chats in. Projects stays available even when your administrator has turned the Cowork tab off.
* Added `inferenceGatewayOidcAuthFlow` and `inferenceVertexWorkforceAuthFlow`, which choose whether identity-provider sign-in for gateway and Vertex workforce-identity credentials runs in the system browser (the default) or through the operating system's Microsoft account broker on Windows and macOS, so sign-in can satisfy Conditional Access policies that require a managed device.
* Added `managedMcpServers[].oauth.authFlow`, which lets a managed connector sign in through the operating system's Microsoft Entra account broker on Windows and macOS, so Conditional Access policies that require a managed device no longer block it. Devices without a broker keep using browser sign-in.
* Added `skillCreationEnabled`, which controls whether users can create and upload their own skills. It defaults to on; setting it to `false` hides the creation and upload surfaces and turns off Claude's skill-creation tools. It appears in the Setup window under workspace restrictions.
* Added `trustBootstrapLocalExec`. Each user is now asked once for consent when the bootstrap configuration includes settings that run local commands, such as credential helpers and local connectors. Set this key to `true` to accept them for everyone in advance. It defaults to `false` and is accepted only from MDM or a local configuration file.
* Added a built-in GitHub connector to `managedMcpServers`: set `server` to `github` and supply your own GitHub OAuth app client ID with the device flow enabled. The new `host`, `toolsets`, and `readOnly` subfields point the connector at a GitHub Enterprise Server instance, choose which toolsets load, and offer read tools only. The connector is also configurable from the Setup window.
* Added support for mounting Windows mapped network drives into the Cowork sandbox, so shell commands and document processing can work with files on network drives, and fixed adding a mapped network-drive folder mid-session being rejected with a message to use the folder picker.
* (breaking) Changed the nested v2 bootstrap response: `deploymentDisplayName` and `deploymentDisplaySubtitle` now sit under `appearance`, and `endUserAttribution` and `userContentRendererUrl` under `workspace`. The flat MDM key names are unchanged.
* Changed `managedMcpServers` and `microsoftAuthBroker` to be supported on standard deployments as well, so an administrator can enable the built-in Microsoft 365 connector by adding it to `managedMcpServers` through MDM. It stays off unless configured.
* Changed where several keys can be delivered from: `claudeAiImport`, `deploymentDisplayName`, and `deploymentDisplaySubtitle` now accept values from MDM and a local configuration file as well as a bootstrap server, and `disableDeepLinkRegistration`, `microsoftAuthBroker`, `userContentRendererUrl`, `inferenceFoundryTenantId`, `inferenceFoundryClientId`, `inferenceCredentialHelper` (with its TTL, timeout, and silent-refresh keys), `inferenceBedrockProfile`, `inferenceBedrockAwsDir`, `inferenceBedrockAwsCliPath`, and `inferenceVertexCredentialsFile` can now be delivered by a bootstrap server. The keys that name a local executable go through the consent prompt above.
* Deprecated `organizationPluginsUrl` and removed it from the configuration reference. The key is still honored, but organization plugins are better configured with `allowedPluginMarketplaces`.
* Updated `enduserAttribution` to the corrected spelling `endUserAttribution`. The previous spelling is still accepted and now records a configuration warning.
* Fixed connector sign-in recovery: connectors no longer ask you to sign in again after a slow startup when the credentials are still valid, and the GitHub connector shows its Reconnect card on the next tool call after its token is revoked on github.com instead of staying stuck.
* Fixed tasks failing with "Couldn't start this task" for the rest of the session when the app launched while the network or the sign-in credential was unavailable.
* Fixed the app losing administrator-enabled features, such as the Chat tab, for the rest of the session when the organization's configuration server was unreachable at launch. It now retries in the background and recovers.
* Fixed the home composer and sidebar still offering Cowork when an administrator has turned the Cowork tab off; Cowork is now hidden instead of greyed out, while Chat and Projects remain available.

**v1.24012.11**

2026-08-03

**General**

* No user-facing changes.

**Code**

* No user-facing changes.

**Cowork**

* No user-facing changes.

**3P**

* Fixed sessions started while configured MCP servers were still connecting having no connector tools until a new conversation was started.
* Fixed the Microsoft 365 connector not appearing after first-time sign-in until the app was restarted.

**v1.24012.9**

2026-07-24

**General**

* No user-facing changes.

**Code**

* No user-facing changes.

**Cowork**

* Fixed plugin hooks silently doing nothing on Windows.

**3P**

* Added the `mcpPersistentAlwaysAllowEnabled` managed configuration key, letting admins disable the persistent "Always allow" approvals for MCP tools while keeping session-scoped approvals available.
* Added the five-level effort selector for Claude Opus 5 in the model picker. Extended thinking is always on for Opus 5.

**v1.24012.0**

2026-07-21

**General**

* Added an option to keep custom plugin marketplaces up to date automatically, and fixed a marketplace refresh reporting success before the sync ran and re-adding an existing marketplace not refreshing its contents.
* Improved keyboard and screen reader support across the app: settings tabs and share-visibility choices respond to arrow keys, dialogs announce meaningful titles, decorative graphics no longer clutter screen reader output, and the find bar, search fields, and pane resize handles show a visible focus outline and announce their size.
* Fixed failed uploads being reported as corrupted or unsupported files, and retries showing a "Server is busy" message for unrelated errors.
* Fixed safety-block notices suggesting you switch models when no alternative model was available for that topic.
* Fixed the app failing to launch when its settings file or logs folder was corrupted, and saved sessions disappearing after a relaunch when one session's stored data was invalid.
* Fixed the app window resizing abruptly and losing its saved size and position when signing in or out; it now animates smoothly in place.

**Code**

* Added iOS Simulator support: Claude Code can build your iOS app, launch the simulator, and verify the result without leaving the session.
* Added an iOS Simulator button to the session titlebar when the agent launches an app in the simulator, so the pane is one click to reopen.
* Added Pause Project, which pauses a project's coordinator and new session spawning from settings and shows a Resume banner above the composer.
* Added screenshot annotation in the composer: click a staged image, open the pencil, and draw with pen, shapes, text, and colors before sending.
* Improved how large sessions open: the newest messages paint first while older history loads in the background.
* Fixed Code sessions affecting the wrong files: background worktree cleanup could switch or reset the main repository checkout when a worktree folder was only partially removed, and new sessions could copy uncommitted files from the original folder.
* Fixed session list problems: finished sessions still showing as running, deleted sessions reappearing as empty "Session not found on disk" entries after an update, archived sessions still appearing active on claude.ai and other devices, and sessions started from claude.ai missing Rename, Archive, and Delete in the sidebar menu.
* Fixed the app freezing when Claude Code updated its configuration file during concurrent use, and web pages in the Browser pane freezing the app with alert and confirm dialogs.

**Cowork**

* Added /usage and /cost to Cowork tasks: an inline card shows your plan limits and the session's usage without sending anything to the model.
* Improved background computer use so it types faster and no longer leaves menus stuck open on screen.
* Updated folder access prompts for cloud Cowork tasks to note that files Claude uses leave your device and are processed on Anthropic's servers.
* Fixed changes to Instructions for Claude sometimes not applying to new sessions, and edits reverting to an earlier version while a session was running, including after an app restart.
* Fixed Cowork workspace problems: the Windows workspace failing to start when its virtual disk files were compressed, a backgrounded shell command leaving a session stuck reporting "already running", and bash commands failing when several subtasks ran them at once.
* Fixed the message input staying stuck in a sending state when a folder access dialog went unanswered.

**3P**

* Added `deploymentDisplayName` and `deploymentDisplaySubtitle` to customize the deployment name and an optional subtitle shown in the account menu and sidebar.
* Added `enduserAttribution`, which shows the signed-in user's identity in the sidebar, account menu, and Code tab, and includes it as the OpenTelemetry `enduser.id` attribute on telemetry sent to your configured collector. Administrators can turn it off, and an existing static `enduser.id` is kept.
* Added `oauth.authorizationUrl` and `oauth.tokenUrl` to managed MCP servers for identity providers that do not serve a discovery document, and `oauth.additionalRedirectReferrerHosts` to allow sign-in callbacks from hosts other than the authorization URL's.
* Added `userContentRendererUrl`, which sets the HTTPS origin that renders artifact and file previews; leave it unset to use the default Anthropic-hosted renderer.
* Added a `broker` option to `inferenceFoundryAuthFlow` that signs in to Azure AI Foundry through the operating system's native account broker on Windows or Company Portal on macOS, so sign-in can satisfy Conditional Access policies that require a compliant device. Windows and macOS only.
* Added a Usage page in Settings for custom deployments, showing token usage across Chat, Cowork, and Code.
* Added Microsoft 365 Teams tools (send to a chat, channel, or thread; create a chat; @mention people) and formatted-body support for Outlook reply drafts.
* Added the 1M context option in the model picker for gateway-discovered models that report the capability in `/v1/models`, without requiring an `inferenceModels` entry.
* Changed telemetry on bootstrap-server deployments to default to disabled until the server explicitly enables it (previously only FedRAMP hosts), and added the ability to disable error and usage reporting through bootstrap configuration.
* Fixed managed MCP connectors: a server that requires authentication now opens a sign-in window even when its configuration does not explicitly enable OAuth, and an `oauth` entry with sign-in fields but a missing or empty `clientId` is now rejected at load with a clear error instead of silently attempting automatic registration.
* Fixed managed MCP tool policies that block all tools by default with per-tool exceptions denying the excepted tools in Claude Code sessions.
* Fixed sessions, skills, and plugins intermittently disappearing after sign-in or configuration changes.
* Fixed the Claude.ai sign-in option being hidden on deployments configured with a bootstrap URL; it is now hidden only when the administrator explicitly disables the deployment mode chooser.
* Fixed the bundled Microsoft 365 connector showing only an opaque tool error when its sign-in expired; it now shows an inline Reconnect card.
* Fixed the token-cap setup fields so the maximum tokens per window and the token cap window hours are required together; setting only one previously produced a cap that enforced nothing.

**v1.22209.3**

2026-07-19

**General**

* Fixed sessions on Windows failing on every turn with a "Socket is closed" error when traffic passed through a corporate proxy that inspects encrypted connections, by updating the bundled Claude Code CLI to 2.1.215. Interrupted responses now retry on a fresh connection instead of ending the turn.

**Code**

* No user-facing changes.

**Cowork**

* No user-facing changes.

**3P**

* No user-facing changes.

**v1.22209.0**

2026-07-16

**General**

* Improved responsiveness while artifacts generate, so typing and scrolling stay smooth during generation.
* Improved the "Add to project" menu to show only projects you can move into, with your own projects listed first.
* Fixed rare freezes when a transcript contained very large whitespace-padded messages or tool output.
* Fixed tool errors blaming an organization policy when a site was actually blocked by your own site permissions or settings.

**Code**

* Added controls for project owners to remove members from a shared project and copy an invite link from the members dialog.
* Added per-row actions to queued messages (Edit in composer, Send now, and Remove), with right-click support.
* Fixed a new session sometimes taking over the directory another session was still working in.
* Fixed Code sessions hanging at startup when skill syncing was slow, and tools on your shell `PATH` staying undetected when shell environment detection timed out at startup.
* Fixed freezes, a stuck "loading earlier messages" spinner, and blank rendering when scrolling back through very large session transcripts or when a running task's output grew very large.
* Fixed the New session button, `⌘N` (or `Ctrl+N` on Windows and Linux), and the project header "+" discarding an unsent composer draft.

**Cowork**

* Improved writing drafts to consistently appear as preview cards before being staged in a connected app such as Slack.
* Fixed documents Claude creates not reliably opening in the editor.
* Fixed files edited by Claude sometimes reading back stale or truncated content on Windows.
* Fixed the chat window freezing and not updating while Claude uses your computer.
* Fixed the document editor sometimes attributing your own typing to Claude while autosaving.
* Fixed working documents disappearing from the Documents panel after a temporary disk error.

**3P**

* Added `disableBrowserExternalNavigation`, which admins can set to `true` in Claude Code's `managed-settings.json` to keep the Code tab's Browser pane limited to localhost for both users and Claude. Local dev servers and file previews are unaffected.
* Added `otlpTracesEnabled` (beta), which also exports OpenTelemetry traces from Cowork tasks and Code sessions to your configured collector.
* Updated the allowed workspace folders policy to also apply to Code sessions on SSH hosts, evaluated against the folders on the remote host.
* Fixed enforcement of the managed Auto mode opt-out.
* Fixed plugins being treated as required by your organization when their marketplace name merely resolved under a required marketplace entry; only the exact entry a name resolves to now applies, so affected plugins can be uninstalled again.
* Fixed saving a skill created in chat failing; skills now save to the app's local skill storage.
* Fixed tools without a configured `toolPolicy` offering only Allow once and Deny; they now show the full set of approval options (Allow for this task, Allow for all tasks) and the prompt-injection warning. Explicit `ask` policies still prompt on every call.

**v1.21459.3**

2026-07-16

**General**

* Fixed installed extensions failing to load and showing an endless loading state.

**Code**

* No user-facing changes.

**Cowork**

* Fixed a status indicator that stayed on after a conversation finished.

**3P**

* No user-facing changes.

**v1.21459.0**

2026-07-14

**General**

* Changed the web-fetch permission prompt to default to "Allow all for this website" when that grant is available; "Allow once" stays the default otherwise, and pressing Enter always answers "Allow once".
* Updated the embedded Claude Code engine to the latest version.
* Fixed a crash on launch when Claude's worktree bookkeeping file couldn't be read or written.
* Fixed brief app freezes when opening terminals or switching sessions on Windows, and when the @ mention menu refreshed the list of open windows.
* Fixed scheduled tasks and routines: editing a routine no longer deletes its one-time schedule, "Run now" no longer silently does nothing until the app restarts, and you can now rename routines and scheduled tasks from the edit dialog.
* Fixed session exports that could produce an archive without the transcript; the transcript is now always included as `transcript.jsonl`, and the export shows a clear error when it can't be included.
* Fixed the "Sign in again" prompt not appearing when a background session was blocked for session freshness, including while the desktop was idle.

**Code**

* Added a browser-style address bar to the preview pane, and a clear message, with the option to open the site in your browser, when a page can't be displayed instead of showing a blank page.
* Added the ability to pin artifacts from the gallery or the artifact viewer, and to filter the gallery to your pinned artifacts.
* Improved SSH session connection handling: messages no longer hang after the computer wakes from sleep, sessions recover from repeated disconnects, and a reconnecting indicator appears while the connection is restored.
* Fixed `permissions.defaultMode` in Claude Code settings being ignored for new sessions after a per-folder permission mode had been chosen.
* Fixed branch switches on large repositories failing after an uncommitted-changes stash timed out, and restored your stashed changes when a switch fails.
* Fixed several session reliability problems: a session could get stuck showing "running" and queue new messages forever, a just-started session could disappear from the sidebar or show "session could not be found" during startup, and streamed responses could break or show a literal "undefined".

**Cowork**

* Added a live word count and a copy button to each document bar above the composer.
* Changed Markdown files Claude delivers to open in the document editor instead of a plain-text preview, without flashing the old viewer first.
* Changed the composer to keep the standard Send button while a response is running: it appears when you type, and sending mid-response queues your message instead of showing a separate Queue button.
* Fixed Claude's mid-task replies not appearing in the conversation; they now show under a collapsed "Working notes" row.
* Fixed screenshots from connected browsers and computer use not being saved to the task folder.
* Fixed text typed in one conversation appearing in other conversations' composers when switching between sessions.

**3P**

* Added `envHelper` and `envHelperTtlSec` subfields to `managedMcpServers`, letting a managed stdio server load environment variables from an admin-provided helper executable.
* Added an All tab to organization plugins that browses and searches every configured marketplace at once, and labeled plugins with their source marketplace so they can be filtered when more than one is configured.
* Added support for the `eu` and `us` multi-region Vertex AI endpoints, required for the newest models with EU and US data residency.
* Added the `disableFeatureDiscovery` key, which hides unprompted feature announcements such as the post-update "What's new" nudge and new-feature tips. Release notes remain available from the menu.
* Fixed remote MCP connectors whose `headersHelper` mints short-lived credentials failing one token-lifetime after connecting: the helper now re-runs before expiry and the refreshed headers are applied to the live connection. The new `headersHelperRefreshBufferSec` subfield of `managedMcpServers` tunes how far ahead of expiry the refresh runs.
* Added the `prefer1m` subfield to `inferenceModels`, which makes a model's 1M-context variant the default picker selection when paired with `supports1m`.
* Added the `toolSearchEnabled` key. When enabled, Code and Cowork sessions load MCP tool schemas on demand instead of placing every schema in context up front, which helps when many configured tools would otherwise crowd the context window. Requires an inference endpoint that forwards `anthropic-beta` request headers.
* Bootstrap-delivered model configuration is now forwarded to Claude Code sessions in third-party deployments.
* Changed the projects environment picker to respect an organization policy that hides Anthropic-managed environments.
* Removed the Beta designation from the `chatTabEnabled` and `chatAdvancedFileAnalysisEnabled` keys; the Chat tab and advanced file analysis are now generally available. Availability is unchanged, and both remain opt-in.
* Fixed a bug affecting third-party plugins installed from external sources (GitHub, URL, or npm).

**v1.20186.9**

2026-07-14

**General**

* Fixed an issue where permission prompts and in-session questions could silently stop appearing after an input-handling error — if Claude asked a question or requested permission and the prompt never showed up, this release fixes that. (Updates the bundled Claude Code CLI to 2.1.209.)

**v1.20186.0**

2026-07-09

**General**

* Fixed `claude://` deep links being ignored when opening one launched the app from a closed state, including on Windows and Linux.
* Fixed device attestation failing on Windows when sending several messages at once.
* Fixed garbled tool summaries in the transcript: descriptions that don't start with a recognized verb (for example "Final verification") now appear as written instead of being mis-conjugated.
* Fixed skill proposal and skill-file cards failing to save with "Couldn't save this skill" when a skill of that name already exists; they now offer "Update skill" and a replace confirmation.
* Fixed the app forgetting your last-used tab (for example Code) after an update or re-login.
* Fixed the menu bar usage menu showing an empty progress bar for extra usage when the spend cap is unlimited.

**Code**

* Added a Troubleshooting option to import Claude Code CLI sessions found on this computer into the session list.
* Fixed a typed `<channel-message>` turn rendering as a spoofable "Message from `{server}`" card instead of as your own text.
* Fixed cross-session messages going missing in the transcript: messages from another session no longer disappear when they arrive in the same turn as other content or when their envelope can't be fully parsed.
* Fixed file links to files outside the working directory, including reports Claude writes to its scratchpad, showing "This file is outside the working directory" instead of opening.
* Fixed the context window indicator and token count staying at the pre-compaction value after compacting a conversation.

**Cowork**

* Fixed admin-configured plugin marketplace sync failing behind corporate proxies on macOS.
* Fixed plugin connectors sometimes missing from the Connectors list and tool permission prompts when they were slow to start.
* Fixed skills saved in a remote session sometimes still returning "Unknown command" right after saving.
* Fixed the "Run this task while your Mac sleeps" setting turning itself off after an app update.

**3P**

* Added `*` wildcard matching for managed MCP `toolPolicy` keys; partial wildcard keys such as `"outlook_*"` in existing configurations now take effect, including any `allow` wildcards, which pre-approve the tools they match. Exact keys and the standalone `"*"` key behave as before.
* Added support for exporting Cowork task telemetry over `otlpProtocol: grpc` on macOS and Linux when no network proxy is configured.
* Fixed Azure AI Foundry sessions failing with an authentication error on every message after interactive Microsoft Entra ID sign-in.
* Fixed gateway-SSO bootstrap dropping cross-origin `managedMcpServers` entries, so admin-provisioned third-party connectors reach the app under device-code sign-in.
* Fixed MCP connectors failing to connect through gateways that optionally request a TLS client certificate, even though the connection test passed.
* Fixed sign-in timing out with identity providers (such as PingFederate) that redirect via a rendered page after authentication.
* Fixed third-party settings ignoring managed configuration: the Claude Code pane now follows `isClaudeCodeForDesktopEnabled`, the Developer tab hides when `isLocalDevMcpEnabled` is off, and the Capabilities and Voice settings no longer appear.

**v1.19367.0**

2026-07-07

**General**

* Added automatic updates on Linux through the Anthropic apt repository, so new versions arrive with `apt upgrade` (and unattended upgrades where enabled).
* Added the ability to archive or delete the current chat, project, task, or coding session directly from the command palette (`⌘K`, or `Ctrl+K` on Windows and Linux).
* Fixed bank payment-verification (3DS) pages not loading during checkout.
* Fixed MCP connectors in artifacts being silently dropped; approving a connector now reliably grants its tools to the artifact, and a previously stuck approval heals itself the next time you approve.
* Fixed repeated crashes on Linux caused by unstable graphics acceleration; the app now turns acceleration off automatically and tells you.
* Fixed the app becoming unresponsive when a session folder is on a slow or disconnected network drive.

**Code**

* Added descriptive branch names for local Code sessions, derived from your first message, in place of the random adjective-noun names.
* Changed the default transcript and composer width to a narrower, more readable column; a width you already chose in Settings → Appearance is preserved.
* Fixed "Open in Finder", "Open in editor", and "Attach to chat" doing nothing, or using the wrong path, for files in the diff panel when the session folder differs from the repo folder.
* Fixed freezes and stalls: while restoring a large number of sessions at startup, while builds or file syncs churned files inside a watched folder, and while the diff panel refreshed during a response.
* Fixed newly trusted folders sometimes failing to start a session with a "workspace is not trusted" error.
* Fixed security-key and phone sign-ins not completing in preview tabs.

**Cowork**

* Added a copyright-access notice in the session timeline when Claude in Chrome first operates on certain news publisher sites.
* Added keyboard access to the preview pane: Tab reaches a "Preview page" control, Enter moves focus into the loaded page, and `F6` (or `Ctrl+F6`) moves it back out.
* Fixed Cowork offering terminal access, and showing an impossible fix suggestion, on devices whose operating system cannot provide the virtualization its isolated environment needs (such as ChromeOS), where every command immediately failed.

**3P**

* Added `inferenceFoundryAuthFlow` to choose how interactive Microsoft Entra ID sign-in for Azure AI Foundry runs: `device-code` (the default, which shows a code to enter at `microsoft.com/devicelogin`) or `browser`, which opens the system browser for an authorization-code (PKCE) sign-in.
* Added `microsoftAuthBroker`; set it to `disabled` to force browser-based Microsoft 365 sign-in instead of the native Company Portal or Windows account broker.
* Added a "session expires soon" warning for Bedrock SSO and AWS-profile sign-in so you can re-authenticate before hitting an error.
* Added a `startupTimeoutSec` option for managed local (stdio) MCP servers and raised the default startup timeout from 10 to 120 seconds, fixing connection failures when a server command downloads packages on first run (for example `uvx` or `npx`).
* Added support for background agents: long-running tasks now stay signed in after your identity provider's access token expires.
* Added the ability for administrators to grant Microsoft 365 write scopes (send mail; edit calendars and files; send Teams chat; mailbox settings) through managed configuration.
* (breaking) Changed the default for Desktop Extensions (`.dxt` and `.mcpb`): they no longer load unless you set `isDesktopExtensionEnabled` to `true` in managed configuration. Previously they loaded by default and only the install UI was blocked.
* Updated `allowedPluginMarketplaces` (beta) so it can be delivered per-user through the bootstrap server; a response that omits the key leaves MDM-provisioned marketplaces in place.
* Fixed a one-time loss of sign-ins on some managed Windows machines after app data moved to a new location.
* Fixed AWS credentials not reaching the Code tab's terminal for Amazon Bedrock configurations that use IAM Identity Center.
* Fixed bundled Microsoft 365 and other MCP connectors failing to connect on networks with corporate TLS inspection (custom root CA).
* Fixed connection tests reporting false failures: the test now runs MCP helper scripts and checks managed configurations exactly as saved, and uses the same Azure AI Foundry endpoint that sessions use.
* Fixed managed MCP connectors failing with a credential-storage error when the server allows anonymous access.
* Fixed the Microsoft 365 connector failing to sign in on Macs enrolled with Microsoft Company Portal.
* Fixed the setup form incorrectly showing "Blocked address" for internal MCP or OAuth servers on IPv6 enterprise networks.

**v1.18286.2**

2026-07-07

**General**

* Updated the embedded Claude Code engine to the latest version.

**Code**

* No user-facing changes.

**Cowork**

* No user-facing changes.

**3P**

* No user-facing changes.

**v1.18286.0**

2026-07-02

**General**

* Fixed `apt update` failing on Linux after uninstalling a Claude that was installed from the apt repository.
* Fixed being asked to sign in repeatedly after a session expired while you were using the app; your in-progress message draft now returns when you sign back in within 10 minutes, and signing out still clears it.
* Fixed being unable to disable, delete, or uninstall plugins from GitHub-connected marketplaces, or to remove those marketplaces.
* Fixed pressing Enter not sending your message when an @mention had no matching results.
* Fixed remote SSH sessions getting stuck in a reconnect loop on very large messages, being lost when the computer woke from sleep mid-reconnect, and occasionally sending the same input twice after reconnecting.
* Fixed setup on Windows getting stuck retrying a download when the download folder was locked or inaccessible.
* Fixed the file-open spinner on Linux staying up after the download completed.

**Code**

* Added a "Choose folder" option to recover a session whose working folder is missing: the conversation forks into the folder you pick and the stuck session is archived.
* Added a "Switch organization" option on the "session not found" page so you can reopen a session link under the right organization.
* Added drag-to-reorder for queued messages, and Steer now works for messages that include images.
* Improved the Code tab's live preview: it now reports honest connection and loading status (including when a page arrives but never finishes loading, or a server overloads itself with requests), adds browser-style Back, Forward, and Reload/Stop controls, and lets you close other preview tabs.
* Fixed background tasks and workflows continuing to show as running after they finished, the session restarted, or the session was stopped.
* Fixed Remote Control sessions spinning forever with no error after you sent a message when the hosting computer was no longer connected.
* Fixed the sidebar project + button opening an empty prompt (or pointing at github.com) for GitHub Enterprise repositories.

**Cowork**

* Added click-to-zoom and drag-to-pan to the fullscreen image viewer.
* Fixed Computer Use teach mode where the Next and Exit buttons sometimes stopped responding until you switched apps and back, and cleared up teach-mode visuals so the screen-edge glow no longer flickers and the status indicator no longer sticks after you exit a guide.
* Fixed dictation dropping back to the text box when started from the mic button in existing sessions.
* Fixed document tools in cloud sessions acting on your local files instead of the session's files.

**3P**

* Added a usage breakdown by model family, source attribution, and usage tips to the `/usage` card.
* Removed automatic addition of Anthropic's default plugin marketplace on third-party deployments, and removed the `disableDefaultPlugins` managed configuration key (which had no effect there). Provision marketplaces via `allowedPluginMarketplaces` (beta).

**v1.17377.2**

2026-07-01

**General**

* No user-facing changes.

**Code**

* No user-facing changes.

**Cowork**

* No user-facing changes.

**3P**

* Added Claude Fable 5 to the model picker for organizations with access.

**v1.17377.1**

2026-06-30

**General**

* Added Linux support: Claude Desktop is now available for Debian and Ubuntu on x64 and arm64, installable as a .deb package.
* Updated the plugin Directory to show admin-configured marketplaces under the Organization tab and refresh them automatically when the source repository updates.
* Fixed plugin and skill downloads stalling for several minutes on a dead connection before retrying; stalled downloads now retry sooner.
* Fixed prompt and tool-detail content missing from OpenTelemetry exports for standard deployments that have not set an explicit content-capture policy; third-party deployments are unchanged.
* Changed zoom in and out to use smaller steps for finer control.

**Code**

* Added an integrated terminal pane and inline image previews in the transcript for SSH sessions.
* Added step-by-step progress and a Stop button while a session's worktree is being set up, so a long checkout on a large repository can be cancelled.
* Added a right-click menu in the Terminal pane with Copy, Paste, and Attach selection as context.
* Updated the transcript to mask API keys and tokens by default; click the eye icon to reveal them.
* Fixed folder access and cross-session requests being rejected after you approved them when permission mode was Auto or Bypass permissions.
* Fixed failed mid-turn message sends (for example, while offline) dropping your text instead of returning it to the input.
* Fixed new session worktrees branching from the currently checked-out branch instead of the repository's default branch, and archived sessions leaving their worktree folders on disk.

**Cowork**

* Fixed a crash when resuming sessions with malformed remote connector data on disk.
* Fixed the workspace download restarting from zero after a network interruption; it now resumes from where it left off and retries automatically.
* Fixed folder and file names containing a dollar sign being misread, which broke file references.
* Fixed dictation immediately dropping back to the text input in existing sessions.
* Fixed an error caused by Claude trying to read a document creation skill that was not available.
* Fixed clicking a built-in workflow (such as `deep-research`) in the activity panel's Skills section showing an empty drawer instead of its name and source.

**3P**

* Added the `allowedPluginMarketplaces` managed configuration key. Configured git repositories appear under the Directory's Organization tab.
* Added an optional `omitOfflineAccess` subfield to the `inferenceVertexWorkforceOidc` configuration. Enable it when an identity provider rejects the `offline_access` scope; the app then prompts for sign-in each time the identity provider token expires instead of refreshing silently.
* Added managed configuration support on Linux: administrators can provision settings in a root-owned `/etc/claude-desktop/managed-settings.json`, validated against the same schema as the macOS and Windows sources.
* Fixed claude.ai sign-in never completing on Windows when an enterprise inference provider is configured.
* Fixed subagents failing with an invalid model error on third-party inference providers.
* Fixed `inferenceModels[].supports1m` being ignored, restoring the 1M-context option in the model picker for Bedrock, Vertex, Foundry, and gateway providers.
* Fixed the Microsoft 365 connector showing an unexpected admin-consent prompt after updating on tenants with restrictive consent policies when the connector's Access setting was blank. Also updated the bundled connector with tools to read the signed-in user's profile and draft reply-all emails.
* Improved expired sign-in handling for third-party inference providers and connectors: a sign-in prompt now appears whichever credential type expired, connector authentication errors are shown in Settings and inline in chat with a Reconnect action, and background Code sessions stay signed in across a credential refresh.
* Fixed several connector reliability issues: connectors silently stopping mid-session after an OAuth refresh failed instead of prompting to reconnect, connectors configured with both OAuth sign-in and custom headers failing to connect, and admin-configured connectors not appearing in a session until they were signed in.

**v1.15962.2**

2026-06-30

**General**

* Updated the embedded Claude Code engine to the latest version.

**Code**

* No user-facing changes.

**Cowork**

* No user-facing changes.

**3P**

* No user-facing changes.

**v1.15962.1**

2026-06-26

**General**

* No user-facing changes.

**Code**

* No user-facing changes.

**Cowork**

* No user-facing changes.

**3P**

* Fixed locally-configured stdio MCP servers being refused in third-party deployments that don't use MDM.
* Fixed third-party MCP connectors disconnecting on every app restart when the OAuth provider returns a non-standard refresh response.
* Fixed Microsoft 365 brokered sign-in failing with "No reply address provided" on managed Macs.

**v1.15962.0**

2026-06-25

**General**

* Fixed a crash on launch caused by an unusually large saved session.
* Fixed the conversation jumping and the Progress panel flashing when opening a completed task.
* Improved keyboard navigation: a message's action buttons are now a single Tab stop, with arrow keys to move between them.

**Code**

* Fixed high background CPU usage when several Code sessions were open in the same large repository.
* Fixed people without a Claude Code seat being sent to the marketing site from `/code`; they now see an in-app organization switcher.
* Added support for custom cron expressions when scheduling local routines.
* Added "Open in VS Code", "Open in Cursor", and similar actions to the file panel, file tree, plan panel, titlebar, and sidebar in SSH sessions.
* Fixed attachment cards for files that exist only inside a session doing nothing when clicked; they now open in the File pane, lightbox, Preview pane, or Files browser.
* Added a "Load more" button to the All sessions list for people with many sessions.

**Cowork**

* Fixed workspace setup repeatedly failing with the same checksum error after a corrupted download, until the cache was cleared.
* Fixed Cowork sessions losing their project after restarting the app.
* Added a one-time prompt before Claude runs a dynamic workflow, explaining what workflows do.
* Improved the time it takes to start a session.

**3P**

* Added a managed `websearch` built-in tool so self-hosted deployments can search the web. Admins configure Brave, Tavily, Exa, or a custom endpoint in managed config, and it is available in both the Cowork and Code tabs.
* Added an `otlpContentCapture` managed setting that lets admins opt in to sending specific categories of unredacted content — user prompts, assistant responses, tool inputs, tool outputs, and raw API request/response bodies — to their OTLP collector.
* Updated the Microsoft 365 built-in connector's `scope` field to accept `MailboxSettings.Read`.
* Fixed managed connectors that lost their connection staying broken with failing tool calls; they now reconnect automatically on the next tool call, including from newly started conversations, and show a message if reconnecting fails.
* Fixed Microsoft 365 connector sign-in failing on Windows because of a broker error.
* Fixed a sign-in loop when your organization's gateway denies access; the app now shows "Access denied" and points you to your administrator.
* Fixed the selected model reverting after restarting the app and resuming a session.
* Added a `disableBundledSkills` managed config key that turns off Claude Code's bundled skills and workflows (such as `deep-research`) on that device.

**v1.15200.0**

2026-06-23

**General**

* No user-facing changes.

**Code**

* Added an inline card for multiple-choice questions from Claude, so you can pick an option and step through each question before your choices are sent as a single reply.
* Fixed the app crashing shortly after opening the Code tab when local session history files are very large.
* Fixed the integrated terminal eventually failing to open new shells after the app had been running for several days on macOS.
* Fixed forked sessions not carrying over pull requests from the original conversation, and pull request rows staying marked as closed after being reopened on GitHub.
* Fixed the @-mention dropdown, side-chat panel, and plan-comment popover rendering, resizing, and dismissing in the wrong window when a session is opened in its own window.
* Fixed an extra tab opening in the system browser when navigating with the Artifacts pane open.

**Cowork**

* Added the ability to delete Cowork sessions from the sidebar, recents, and Spaces views.

**3P**

* Published the v2 bootstrap-response JSON schema (nested format). The v1 flat schema remains supported.
* Removed support for installing connector extensions from local `.mcpb` and `.dxt` files.
* Fixed the Setup panel being locked when only the auto-update policy was deployed via MDM.
* Fixed connectors configured by your organization not appearing until restart after first sign-in.
* Fixed the model picker dropping to "Default model" mid-session when a gateway's model-list response was temporarily degraded.

**v1.14271.0**

2026-06-18

**General**

* Fixed the app prompting you to sign in again every day when your claude.ai session was more than a day old.
* Fixed Claude Design links in chat navigating the app in place instead of opening Claude Design.
* Fixed the app showing a blank window when a network proxy redirects the connection to Claude.

**Code**

* Changed routines to count against your regular usage limits instead of a separate daily included-run limit, and removed the included-runs indicator.
* Updated the model picker to show restricted models as non-selectable with an explanatory badge, and to reflect your organization's allowed default model.
* Fixed HTML and SVG file previews showing black text on a dark background in dark mode.
* Fixed menus and popovers opening behind the preview panel.

**Cowork**

* Fixed Claude in Chrome file uploads failing for files in the session's shared folders and outputs.
* Fixed scheduled tasks leaving earlier processes running after each scheduled run.
* Fixed Windows file paths showing garbled characters in the folder access approval card, and reduced unnecessary folder access denials when allowed workspace folders are configured.

**3P**

* (breaking) Changed the `chatCodeExecutionEnabled` managed configuration key to `chatAdvancedFileAnalysisEnabled`. It still lets Claude analyze attached files such as spreadsheets and presentations by running code in a sandbox scoped to the session's attachments, and remains off by default. Update any managed configuration that sets the old key.
* Deprecated the `betaFeaturesEnabled` managed configuration key; use the per-feature keys `chatTabEnabled` and `chatAdvancedFileAnalysisEnabled` instead. The Beta label in the Setup window is now informational only, and the Beta label has been removed from the built-in Microsoft 365 connector presets.
* Added the `inferenceSessionLifetimeSec` managed configuration key. Set it to your identity provider's session lifetime to show users a re-authenticate reminder before their sign-in expires.
* Added `~` and environment variable expansion (such as `%APPDATA%` and `%OneDriveCommercial%`) to the `allowedWorkspaceFolders` setting, so folder paths can vary per user.
* Added a per-folder pre-select option to `allowedWorkspaceFolders` so an administrator-configured folder can appear as a ready chip when users start a new task, and removed the "Create workspace folder?" prompt for administrator-configured folders.

**v1.13576.0**

2026-06-16

**General**

* Improved find-in-page to search the entire session transcript instead of only the text scrolled into view, and the find bar now reliably takes keyboard focus when opened.
* Added a unified Artifacts view that lists your chat, Code, and Cowork artifacts in one searchable place, with a "New artifact" menu and a "Filter by" control to narrow the list by source.
* Fixed keyboard shortcut conflicts failing silently. Assigning a shortcut already held by another app now tells you and keeps your previous shortcut working, and Quick Entry registration errors now appear in Settings.
* Fixed the first-run notification explaining that Claude keeps running in the notification area never appearing on Windows.

**Code**

* Added running dev servers to the Background tasks panel, with stop and open-preview actions.
* Improved the Code file viewer: images, video, and audio now play inline instead of showing as text, and Markdown, CSV, and image files refresh automatically when Claude edits them.
* Updated the model picker. The three headline models appear at the top level with older models and context-size variants under "More models", each model shows a capability description, and currently-unavailable models appear disabled instead of failing when selected.
* Updated the in-session artifact panel: switch between a session's published artifacts from the title dropdown, see when an artifact was last updated, copy a share link, and open, share, or delete the artifact from the overflow menu.
* Changed the Code sessions tab from "Projects" to "All sessions". It now lists your non-project sessions alongside project sessions and adds a multi-select Environment filter.
* Fixed pull request status checks. Failures now show a small warning indicator on the branch row instead of repeated error popups, the "status couldn't be checked" warning appears less often and can always be dismissed, and only GitHub CLI sign-in problems still raise a notification.

**Cowork**

* Fixed corrupt plugin downloads crashing or hanging the app.
* Fixed skills sometimes staying on an older version after being edited until toggled off and on.

**3P**

* Added the Chat tab as a beta feature controlled by the `chatTabEnabled` managed configuration key. The separate `chatCodeExecutionEnabled` key lets Claude analyze attachments and create files such as spreadsheets and presentations by running code in an isolated sandbox scoped to the session's attachments, and is off by default.
* Added the `betaFeaturesEnabled` managed configuration key. Setting it to false disables every beta feature in the deployment, including the Chat tab.
* Added Bedrock Mantle as an inference provider option. It reuses the existing `inferenceBedrockRegion` and `inferenceBedrockBaseUrl` managed configuration keys and authenticates with a bearer token or a credential helper.
* Added `anthropicFamilyTier` and `isFamilyDefault` to managed `inferenceModels` entries. Tag each configured model with the Claude tier it stands in for so tier shortcuts like opus and sonnet resolve to your configured model IDs instead of the canonical names your provider may not route.
* Added the `inferenceBedrockAwsCliPath` managed configuration key to set the AWS CLI's absolute path. This fixes aws sso login failing when the app is launched from Finder on macOS and the CLI is not on the default search path.
* Fixed Google Workspace connectors never starting their OAuth sign-in. The MCP client identifier the app sends to connected servers is now `claude-desktop-3p`, changed from `custom3p-desktop`, so update any MCP server allowlists or log filters that match the old value.
* Fixed the managed Tool policy `*` entry being ignored. It now applies as the default for any tool not listed by name.
* Fixed organization plugins sometimes not opening from the Directory right after launch or update.
* Fixed several connection and sign-in issues: Bedrock sessions now prompt to sign in again after AWS IAM Identity Center expires instead of failing with repeated credential errors, remote MCP connectors no longer stay Connected after a non-refreshable access token expires, the connection test now passes against gateways that optionally request a TLS client certificate, signing in after signing out no longer needs a double click, and sign-in recovery no longer uses stale configuration after a server-side update or leaves the model picker empty until restart.

**v1.12603.1**

2026-06-11

**General**

* Added Find Next and Find Previous keyboard shortcuts to in-app search.
* Fixed preview panes stealing keyboard focus from the chat input when they reloaded or navigated.
* Fixed sessions failing to start after your sign-in expired — the app now prompts you to sign in again.

**Code**

* Added the Files panel to remote and SSH sessions — search the session's files and open them in the viewer — plus a Show in Files button in the file viewer.
* Added a running-tasks button to the activity indicator that opens the Tasks panel, and Bash rows in the Background tasks panel now open to show their output, including a live tail while the command runs.
* Fixed SSH sessions: forking no longer opens an empty conversation, and connections no longer fail with "Failed to upload file" errors on remotes first set up by early-2026 versions of the app.
* Fixed renaming a session while its title was still generating — the generated title no longer overwrites the name you set.
* Fixed the Pull Requests view showing "No open pull requests" when GitHub isn't connected — it now prompts you to connect.
* Added model-picker memory — the picker now remembers your last model choice.

**Cowork**

* Fixed scheduled tasks firing many duplicate runs at once when the computer wakes from sleep.
* Fixed remote sessions re-prompting for access to folders you had already trusted.
* Fixed plugins becoming corrupted when they synced while you switched accounts.

**3P**

* Added the built-in Microsoft 365 connector — admins can configure it from the Setup window's server presets. Users sign in through their browser, and Claude can search and read Microsoft 365 mail, calendar, OneDrive, and SharePoint. It requests read-only access by default; admins can grant additional read scopes, such as Teams channel messages and meeting transcripts, with the managed server entry's scope setting.
* Deprecated the "sso" value for the inferenceGatewayAuthScheme managed configuration key in favor of inferenceCredentialKind "interactive" — existing configurations keep working and log a deprecation warning.
* Added the inferenceVertexOAuthLoginHint managed configuration key to pre-fill the Google account chooser when signing in to Vertex AI, so users in organizations federated to a third-party identity provider land on the right account automatically.

**v1.11847.5**

2026-06-09

**General**

* Fixed Clear Cache and Restart signing you out instead of just clearing caches.
* Fixed mouse back and forward buttons not navigating on macOS for mice managed by driver software like Logitech Options+, and added trackpad swipe navigation.
* Fixed organization plugins sometimes failing to open right after app launch, and the plugin directory now offers Install again after an uninstall.
* Fixed connector, Chrome extension, and plugin toggles in the composer's "+" menu not responding when you click directly on the switch.
* Fixed an issue where signing in could leave the app unable to start sessions until it was restarted.
* Fixed shell-exported custom request headers not reaching Claude Code sessions.

**Code**

* Fixed Claude losing its coding instructions, file-link formatting, and worktree context after a session resumed from idle.
* Fixed the preview pane sometimes connecting to an unrelated dev server that was already using the configured port, and it now reopens the dev server you last picked for each project.
* Improved responsiveness in Code sessions: smoother streaming of long code blocks, quicker side-panel shortcuts, and less delay opening cloud sessions with many screenshots.
* Fixed popovers, dialogs, and the rewind picker not appearing — and typed characters jumping to the end of the composer — when a Code session is opened in its own window.
* Fixed the slash-command menu opening behind the side chat panel.
* Fixed the source-branch picker showing nothing for SSH sessions with worktree enabled.

**Cowork**

* Added a "Free Up Cowork Disk Space" option under Help > Troubleshooting, and Cowork now cleans up caches and old temporary files automatically when its workspace disk runs low.
* Improved the read/unread toggle on sidebar sessions: it now works on the currently open session, has a larger click target, and shows a tooltip describing what a click will do.

**3P**

* Added support for the Fable model family, and for Mythos where your organization has access.
* Fixed sign-in failing with external identity providers that reject the offline_access scope — admins can now disable the automatic append.

**v1.11187.4**

2026-06-05

**General**

* Fixed reinstalling Claude on Windows failing after an uninstall when IT had installed it for all users.
* Fixed the app not starting automatically at login on Windows.
* Added a banner when an update fails to install, instead of failing silently.
* Fixed built-in connectors staying disconnected after a crash — existing sessions now reconnect them automatically, and disconnecting a built-in connector now signs it out and keeps it disconnected across restarts.

**Code**

* Added math rendering for inline and block expressions in Claude Code transcripts.
* Added Ultracode to the effort slider, which selects the highest effort level and turns on dynamic workflows for the session.
* Added drag-to-reorder and A→Z sorting for projects in the Claude Code sidebar.
* Added triple-click to select a whole code block, plus right-click menu actions to copy a code block or inline code, in Claude Code transcripts.
* Fixed resuming Code sessions when the working folder had moved or been deleted — sessions saved with a \~ path no longer show as missing or re-prompt for trust, and a deleted remote folder now reports clearly and offers a Fork session button instead of retrying in a loop.

**Cowork**

* Added a low-disk-space warning before Cowork downloads the files it needs to run.
* Added in-session effort and thinking controls for local Cowork projects.
* Updated the New project folder picker to default to your Claude data folder (\~/Claude/Projects) instead of \~/Documents.
* Fixed Claude reporting that a skill was updated when the change was never saved to your account.
* Fixed the /schedule command in Cowork showing as unavailable.

**3P**

* Fixed managed connectors and SSO sign-in requesting broader OAuth scopes than the administrator configured.
* Fixed three Bedrock sign-in and session issues: SSO sign-in failing behind corporate proxies that intercept secure traffic, expired SSO tokens prompting a new sign-in every hour instead of refreshing automatically, and resumed sessions failing on their first message.