# Get started with Cowork (Legacy)
Source: https://claude.com/docs/cowork/get-started-legacy

Start a Cowork session where Chat and Cowork are separate options, choose an approval mode, work in a local folder, and set standing instructions.

In a Cowork session, you describe an outcome and Claude works through the steps to reach it, such as reading files, using your connectors, and creating documents. Start your first session on claude.ai or in Claude Desktop, then choose when Claude asks for your approval.

> [!NOTE]
>
> This page is for accounts where the message box shows **Chat** and **Cowork** as separate options. If yours doesn't, check [Claude Cowork and chat in one conversation](/docs/cowork/overview) for how to start.

These topics are covered on other pages:

* **What Cowork can do**: check the [Cowork overview](/docs/cowork/overview)
* **Managing Cowork for an organization**: check [Manage Cowork on Team and Enterprise plans (Legacy)](/docs/cowork/team-enterprise-legacy) and [Monitoring](/docs/cowork/monitoring)
* **Using Cowork on your phone or across devices**: check [Use Cowork on web, desktop, and mobile](/docs/cowork/surfaces)

## Start a Cowork session

You start a Cowork session from the same message box as a chat.

1. **Open Claude.** Go to [claude.ai/new](https://claude.ai/new) or open Claude Desktop.
2. **Select Cowork.** In the message box, select **Cowork**.
3. **Describe the outcome.** Enter what you want done in everyday language.
4. **Send the message.** The session starts.

Check [Cowork is missing from the message box](#cowork-is-missing-from-the-message-box) if you don't see the option.

Choose an [approval mode](#choose-when-claude-asks-for-approval) to set when Claude asks before it acts.

## Choose when Claude asks for approval

The approval mode controls when Claude asks you before taking an action, such as using a connector. Select a mode from the picker below the message box. The menu's text for a mode appears when you hover over it.

| Mode in the menu | Label on the picker | What the menu says |
| - | - | - |
| **Manually approve** | **Manual** | Claude asks before using new tools or opening new sites. |
| **Automatically approve** | **Auto** | Claude runs on its own and pauses to ask if anything looks unsafe. |
| **Skip all approvals** | **Skip** | Claude never pauses, even for unsafe actions. |

Conditions such as these change which modes you can pick:

* **Team and Enterprise plans**: an admin decides which modes members get. **Automatically approve** appears unless it's off for your organization, and **Skip all approvals** appears after an admin allows it. If neither is available, the picker doesn't appear.
* **Model**: a mode you can't use with the selected model is grayed out.

**Automatically approve** and **Skip all approvals** also apply to your connectors. In **Skip all approvals**, tools set to **Needs approval** run without asking you. [Set tool permissions](/docs/connectors/getting-started#manage-or-disconnect-a-connector) to choose what Claude can use in each connector.

> [!NOTE]
>
> **Skip all approvals** can put your data at risk. Check [Use Cowork safely](/docs/cowork/safety) before you select it.

## Work in a folder on your computer

You need Claude Desktop to work in a folder on your computer.

1. **Select Cowork.** In Claude Desktop, select **Cowork** in the message box.
2. **Open the picker.** Click **Project or folder** below the message box.
3. **Choose the folder.** Select a folder from the list, or click **Add folder** at the end of the menu to browse for one.

On claude.ai, the picker reads **Project** and lists your projects.

Claude can ask to permanently delete files in the folder. If you click **Allow**, the permission covers the whole folder for the rest of the session, including files other than the one Claude names. Deleted files can't be restored.

## Give Claude standing instructions

Standing instructions save you from repeating your preferences, conventions, or background in every session. You can set them for your whole account or for one folder.

### Instructions for every session

Global instructions apply to all Cowork sessions. To set them:

1. Go to [**Settings > Cowork**](https://claude.ai/settings/cowork).
2. Click **Edit** next to **Global instructions**.
3. Type your instructions and click **Save**.

### Instructions for one folder

To set instructions for a folder you've selected in a session, add a file named `CLAUDE.md` to it and describe how you want Claude to work there. You can create and edit the file yourself or ask Claude to. When Claude reads or changes the file, the session lists it as **Folder instructions**.

## Delete a task

You control your Cowork tasks and can delete a task at any time using the "Delete" option (click "⋮" next to the task, or select tasks from your Tasks list and click the trash icon). Your Cowork task will be removed from your task history immediately, and deleted from our backend storage systems within 30 days, in accordance with our [data retention periods](https://privacy.claude.com/en/articles/7996866-how-long-do-you-store-my-organization-s-data).

## Troubleshooting

### Cowork is missing from the message box

The **Chat** and **Cowork** options are hidden in cases such as these:

* **Chat and Cowork are combined for your account**: describe the task in any new conversation, without selecting anything first. Check [Claude Cowork and chat in one conversation](/docs/cowork/overview) for what changed.
* **Incognito is on**: Cowork isn't available in an incognito chat. Turn off incognito to bring the options back.
* **Your organization has turned off Cowork**: if **Settings > Cowork** in Claude Desktop shows "Cowork isn't enabled for your organization", ask an admin to turn it on.
* **Cowork in the cloud is off for you**: on Team and Enterprise plans, Cowork on the web and mobile needs **Cowork in the cloud**, which is off by default on Enterprise plans. Check [Turn cloud sessions on or off](/docs/cowork/team-enterprise-legacy#turn-cloud-sessions-on-or-off) for who gets it.

If selecting **Cowork** asks you to upgrade, your plan doesn't include it.

### Setting up Claude's workspace...

Claude Desktop is downloading the workspace for running tasks on your computer.

### Claude stopped working on my task

For local sessions, ensure the Claude Desktop app was open throughout the entire task. If the app was closed or your computer went to sleep, the session may have ended. Sessions in the cloud keep running in the background, so open the session from any device to check its progress.

### I'm hitting usage limits quickly

Multi-step tasks use more of your usage than quick questions. Group related work into one task, start a new conversation for unrelated work, and check your usage in [**Settings > Usage**](https://claude.ai/settings/usage). Check [Usage limit best practices](https://support.claude.com/en/articles/9797557-usage-limit-best-practices) for more ways to use less.

### Files aren't appearing where expected

Check that you've granted Claude the appropriate file access permissions. Review the output location Claude specified when completing the task.

## Next steps

* [Organize work with projects](/docs/cowork/guide/projects) to keep folders, instructions, and memory together for recurring work
* [Install plugins](/docs/cowork/guide/plugins) to add skills and connectors for your role
* [Schedule recurring tasks](/docs/cowork/scheduled-tasks) to run a task on a cadence