# Set up Cowork (local mode) for a HIPAA-ready organization
Source: https://claude.com/docs/cowork/hipaa-setup

Prepare members' computers to run Cowork (local mode) under the HIPAA configuration. Covers the Claude Desktop policy, network limits, and local data.

The unified HIPAA configuration is an organization setting on Claude Enterprise plans, for organizations that handle protected health information (PHI) and have a Business Associate Agreement (BAA) with Anthropic. It includes chat, Claude Code (local mode), Cowork (local mode), unified Claude, Claude Code cloud sessions, scheduled tasks that run in the cloud, and Remote Control. It doesn't include Cowork in the cloud outside unified Claude. It also restricts features in these products.

Some organizations have the earlier HIPAA configuration for Claude Code (local mode) and Cowork (local mode) instead. On this page, "the HIPAA configuration" means either one. If your organization has [enabled HIPAA for chat only](https://support.claude.com/en/articles/17318731#h_d7ce2e58e2), it has neither one.

> [!NOTE]
>
> "(local mode)" means a local session, not a session that runs in the cloud. Local sessions run in one of these places:
>
> * Claude Code in the terminal
> * Claude Code in the Code tab of Claude Desktop
> * Cowork in Claude Desktop
>
> The Claude Code extensions for VS Code and JetBrains aren't part of (local mode). They keep working with the HIPAA configuration applied, but your BAA doesn't cover them. See the [Implementation Guide](https://trust.anthropic.com/resources?s=l1wrssd9hsbi4gak0tp5a6\&name=%5Banthropic%5D-hipaa-ready-offering-implementation-guide) for the full list of Eligible Services.

This page is for the IT or security administrator who manages the macOS and Windows computers where members run [Cowork](/docs/cowork/overview) in Claude Desktop. Other readers start on a different page:

* **The Primary Owner, who applies the HIPAA configuration**: see [Unified Claude Coverage for HIPAA customers](https://support.claude.com/en/articles/17318731) for what your BAA covers and how to apply the configuration
* **Administrators who prepare computers for Claude Code in the terminal**: see [Set up Claude Code for a HIPAA-ready organization](https://code.claude.com/docs/en/hipaa-setup)
* **Administrators of a third-party deployment**: see [Legal and compliance](/docs/third-party/claude-desktop/legal). The HIPAA configuration doesn't apply to [Claude Desktop on third-party platforms](/docs/third-party/claude-desktop/overview)

The table shows when to do each part of the setup:

| When | What to do |
| :- | :- |
| Before the HIPAA configuration is applied | [Prepare computers](#prepare-computers-before-the-hipaa-configuration-is-applied) |
| After the HIPAA configuration is applied | Applying the configuration can turn Cowork off. [Check that Cowork is on and confirm the HIPAA configuration](#confirm-the-hipaa-configuration-in-claude-desktop) |
| Ongoing | [Manage Cowork data on each computer](#manage-cowork-data-on-each-computer) |
| When a member reports an error | [Troubleshoot Cowork on a managed computer](#troubleshoot-cowork-on-a-managed-computer) |

## Prepare computers before the HIPAA configuration is applied

We recommend you start with the tasks in this section and complete them before the Primary Owner applies the HIPAA configuration.

Ask members to back up local work. After the configuration is applied, their computers can permanently delete Cowork (local mode) tasks that have been inactive for 30 days, or for [the cleanup period you set](#when-claude-desktop-deletes-cowork-tasks). Moving from the earlier (local mode) configuration doesn't delete local work. The cleanup that already runs on members' computers continues.

Some tasks need an Owner of your Claude organization, so arrange these requests early:

* **Your organization ID**, for the [Claude Desktop policy](#deploy-the-claude-desktop-policy)
* **The network setting for Cowork**, in [Limit network access for Cowork shell commands](#limit-network-access-for-cowork-shell-commands)
* **Checking that Cowork is on** after the configuration is applied, in [Confirm the HIPAA configuration in Claude Desktop](#confirm-the-hipaa-configuration-in-claude-desktop)

### Update Claude Desktop

The HIPAA configuration requires Claude Desktop v2.19675.0 or later. To read the installed version, see [Check your version](https://code.claude.com/docs/en/desktop#check-your-version).

For organizations with the HIPAA configuration, Anthropic's servers reject requests from versions older than the minimum version. Anthropic raises the minimum version over time.

On an older version, members see an **Update required** dialog that tells them to update Claude Desktop. The dialog's text names Code, but members see it in Cowork too. What the dialog offers depends on whether automatic updates are on:

* **Automatic updates are on**: the dialog has an **Update now** button
* **You turned off automatic updates** with the [`disableAutoUpdates`](/docs/third-party/claude-desktop/configuration#disableautoupdates) key: the dialog tells the member to ask their administrator. Deploy each new version with your device management tool. On macOS, and on Windows where Claude Desktop was installed from the `.msix` package, once the newer version is on the device the dialog has an **Update now** button instead.

### Allow network access for Claude Desktop

Allow the Anthropic hosts listed in [Desktop network access requirements](https://code.claude.com/docs/en/desktop#network-access-requirements) through your proxy and firewall. Claude Desktop reaches them over HTTPS on port 443. The table shows what Claude Desktop uses three of those hosts for. The setup on this page depends on all three.

| Host | Needed for |
| :- | :- |
| `claude.ai` | Sign-in, the Claude Desktop interface, and your organization's settings |
| `api.anthropic.com` | Claude API requests, update checks, and the status that tells Claude Desktop the HIPAA configuration is on |
| `downloads.claude.ai` | The virtual machine image that Cowork runs shell commands in, the Claude Code binary, and app updates |

### Deploy the Claude Desktop policy

A Claude Desktop policy is a set of settings that your device management tool installs on each computer, as a configuration profile on macOS or as registry values on Windows. You can use one to restrict sign-in to your organization, turn off local MCP servers and desktop extensions, and keep session content out of [Cowork monitoring](/docs/cowork/monitoring) events.

The policy in this section is a sample that we recommend as a starting point. Your organization is responsible for deciding what its own environment needs and for confirming that its configuration meets those needs.

The following sample sets four keys that you could add to the Claude Desktop policy your organization deploys. If your organization doesn't deploy one yet, [Enterprise configuration](https://support.claude.com/en/articles/12622667-enterprise-configuration) explains how to deliver a policy with your device management tool.

> [tab] macOS
>
> Add these keys to a configuration profile for the `com.anthropic.claudefordesktop` preference domain:
>
> ```xml theme={null}
> <key>forceLoginOrgUUID</key>
> <string>xxxxxxxx-xxxx-xxxx-xxxx-xxxxxxxxxxxx</string>
> <key>isLocalDevMcpEnabled</key>
> <string>false</string>
> <key>isDesktopExtensionEnabled</key>
> <string>false</string>
> <key>otlpContentCapture</key>
> <string>[]</string>
> ```

> [tab] Windows
>
> Write these values under `HKLM\SOFTWARE\Policies\Claude`:
>
> ```reg theme={null}
> Windows Registry Editor Version 5.00
>
> [HKEY_LOCAL_MACHINE\SOFTWARE\Policies\Claude]
> "forceLoginOrgUUID"="xxxxxxxx-xxxx-xxxx-xxxx-xxxxxxxxxxxx"
> "isLocalDevMcpEnabled"="false"
> "isDesktopExtensionEnabled"="false"
> "otlpContentCapture"="[]"
> ```

The sample writes every value as a string, including `false` and `[]`. [Value types](/docs/third-party/claude-desktop/configuration-format#value-types) lists the other encodings Claude Desktop accepts.

> [!NOTE]
>
> The Claude Desktop policy is separate from Claude Code's managed settings, which [also apply to Cowork](#check-which-claude-code-managed-settings-apply-in-cowork).

#### What each Claude Desktop key does

The table shows what to set each key to and what Claude Desktop enforces for it. The key names link to the [configuration reference](/docs/third-party/claude-desktop/configuration), which describes third-party deployments. Some of its keys apply only to third-party deployments, such as `allowedEgressHosts` and `otlpEndpoint`.

| Key | Value | What Claude Desktop enforces |
| :- | :- | :- |
| `forceLoginOrgUUID` | Your organization ID, which an Owner can copy from [claude.ai admin settings](https://claude.ai/admin-settings/organization) | After a member of your organization signs in, Claude Desktop switches them to your organization. Anyone else sees a page that reads "This account is not approved by your enterprise admin" and can only log out |
| [`isLocalDevMcpEnabled`](/docs/third-party/claude-desktop/configuration#islocaldevmcpenabled) | `false` | Members can't add local MCP servers to chat or Cowork. Local MCP servers that plugins provide stop loading too, including plugins your organization distributes. Claude Desktop also skips the setup that connects it to the Claude in Chrome extension |
| [`isDesktopExtensionEnabled`](/docs/third-party/claude-desktop/configuration#isdesktopextensionenabled) | `false` | Installed desktop extensions stop loading, and members can't install new ones |
| [`otlpContentCapture`](/docs/third-party/claude-desktop/configuration#otlpcontentcapture) | `[]` | Cowork monitoring events carry metadata only |

Cowork monitoring sends events to the OpenTelemetry collector that your organization sets up. When `otlpContentCapture` isn't set, those events can include prompt text, model responses, and tool inputs.

> [!WARNING]
>
> Check these values before you deploy:
>
> * **`otlpContentCapture`**: write the two characters `[]`. Claude Desktop reads an empty string as if the key weren't set, and Cowork monitoring events can then include prompt text, model responses, and tool inputs.
> * **`forceLoginOrgUUID`**: if you deploy a value that Claude Desktop can't read as an organization ID, nobody can use the app on that computer. Members see "Sign-in is blocked by this device’s configuration".

#### Confirm the Claude Desktop policy loaded

Claude Desktop applies these keys when it starts, so quit Claude Desktop on a managed computer and open it again first. The table shows how to check each key.

| Key | How to check it |
| :- | :- |
| `isLocalDevMcpEnabled` | After the `isDesktopExtensionEnabled` check in the next row passes, open the [**Local MCP servers** settings](https://claude.ai/desktop/settings/desktop/developer) in a browser on that computer. Claude Desktop shows a notice that developer MCP servers are disabled on this device |
| `isDesktopExtensionEnabled` | In a browser on that computer, open the [**Extensions** page in **Settings**](https://claude.ai/desktop/settings/desktop/extensions). Claude Desktop shows "Extensions are disabled on this device" |
| `forceLoginOrgUUID` | Sign in with an account that isn't in your organization. Claude Desktop shows "This account is not approved by your enterprise admin" |
| `otlpContentCapture` | Run a Cowork task and read the events your [Cowork monitoring](/docs/cowork/monitoring) collector receives. They contain no prompt text, model responses, or tool inputs |

The first two checks show that a feature is off on that computer, not which setting turned it off. To see what Claude Desktop read from the policy, go to **Help > Troubleshooting > Generate Diagnostic Report** and click **Export to file**. In the saved `.zip` file, `managed-config.txt` lists each of the two keys with its value, marked as a default if the policy didn't set it. If the report has no such file, Claude Desktop read no key from the policy.

### Check which Claude Code managed settings apply in Cowork

Cowork runs Claude Code on the member's computer, so Claude Code's [managed settings](https://code.claude.com/docs/en/managed-settings) apply to Cowork tasks as well as to the terminal.

To control how long a computer keeps Cowork tasks, set [`cleanupPeriodDays`](#when-claude-desktop-deletes-cowork-tasks). It's a Claude Code managed setting, not a Claude Desktop policy key, so you deliver it through Claude Code's managed settings even if your organization uses only Cowork. [Deploy managed settings](https://code.claude.com/docs/en/hipaa-setup#deploy-managed-settings) on the Claude Code setup page has a sample that sets it.

Cowork tasks read only the managed settings that are on the computer itself:

* **A `managed-settings.json` file on the computer, or a Claude Code policy from your device management tool**: Cowork tasks read these settings
* **[Server-managed settings](https://code.claude.com/docs/en/server-managed-settings)**: Cowork tasks never receive them. Keep the file or the device management policy on each computer even when an Owner delivers the same keys from claude.ai

`cleanupPeriodDays` works differently, because Claude Desktop reads it and the task doesn't. [When Claude Desktop deletes Cowork tasks](#when-claude-desktop-deletes-cowork-tasks) says which sources Claude Desktop reads.

The table shows what Cowork does with the keys from the Claude Code setup page, and with other Claude Code keys that change how Cowork works.

| Claude Code key | What happens in Cowork |
| :- | :- |
| `cleanupPeriodDays` | With the HIPAA configuration applied, Claude Desktop [deletes inactive Cowork tasks](#when-claude-desktop-deletes-cowork-tasks) after this many days |
| `allowedProviders` | With `anthropic` in the list, Cowork tasks start as usual. Without it, no Cowork task starts |
| `forceLoginMethod`, `forceLoginOrgUUID` | Cowork tasks skip both checks, because Claude Desktop signs the task in. Set `forceLoginOrgUUID` in the [Claude Desktop policy](#deploy-the-claude-desktop-policy) |
| `permissions.deny` | A rule that denies `Bash` with no pattern also stops Claude from running shell commands in Cowork |
| `allowManagedPermissionRulesOnly` | In a Cowork task that asks before edits, Claude can't write to the folders a member connects until you [add allow rules for those folders](https://code.claude.com/docs/en/managed-settings#keep-cowork-folder-access-when-only-managed-rules-apply) |
| `allowManagedMcpServersOnly` with an empty `allowedMcpServers` | The key doesn't apply to connectors or Cowork's built-in tools. MCP servers that plugins provide are blocked |
| `disableSideloadFlags` | Claude Desktop passes no plugins to Cowork tasks |
| `sandbox.enabled` with `sandbox.failIfUnavailable` | On Windows, Cowork tasks fail with [Sandbox required but unavailable](#sandbox-required-but-unavailable) |

Apart from `cleanupPeriodDays`, Claude Code's managed settings stop applying to Cowork if the Claude Desktop policy sets `requireCoworkFullVmSandbox` to `true`. With that key set, Claude Code runs inside Cowork's virtual machine, where it [doesn't read the computer's managed settings](https://code.claude.com/docs/en/managed-settings#where-and-when-a-policy-applies). If you rely on those settings for Cowork, leave the key out of the Claude Desktop policy.

### Limit network access for Cowork shell commands

Cowork runs shell commands in a virtual machine (VM) on the member's computer. An Owner sets which hosts the VM can reach, in your organization's settings.

To restrict which hosts the VM reaches, you can ask an Owner to go to [**Organization settings > Capabilities**](https://claude.ai/admin-settings/capabilities) and turn off the **Allow network egress** toggle under **Code execution**. Turning the toggle off has these effects:

* **Cowork**: the VM reaches only `anthropic.com` and `claude.com` hosts, plus your OpenTelemetry collector if [Cowork monitoring](/docs/cowork/monitoring) is set up
* **Chat**: the toggle also applies to code execution in chat
* **[Web search](#turn-off-web-search-in-cowork) and connectors**: neither goes through the VM, so the toggle doesn't limit them

If Cowork tasks need other hosts, such as a package registry, the Owner turns on the **Allow network egress** toggle and uses these controls:

* **Domain allowlist**: the Owner selects a preset list of domains. With the HIPAA configuration applied, the **All domains** option is unavailable
* **Additional allowed domains**: the Owner adds each domain your organization needs

If **All domains** is still selected when your organization applies the HIPAA configuration, the VM reaches only `anthropic.com` and `claude.com` hosts, plus your OpenTelemetry collector if Cowork monitoring is set up. Entries in **Additional allowed domains** have no effect. To avoid or undo this, ask the Owner to select a different **Domain allowlist** option.

Applying the unified configuration, including a move from the earlier one, turns off the **Allow network egress** toggle unless an Owner accepted its terms. If Cowork tasks need other hosts, ask an Owner to turn it on. Applying the unified configuration can turn off other settings too. See [Unified Claude Coverage for HIPAA customers](https://support.claude.com/en/articles/17318731).

### Turn off web search in Cowork

Web search in Cowork follows your organization's web search setting. Applying the HIPAA configuration doesn't change it. If web search is on and your organization's own policy forbids it, turn it off at one of these levels:

* **For your whole organization, in chat and Cowork**: ask an Owner to go to [**Organization settings > Capabilities**](https://claude.ai/admin-settings/capabilities) and turn off the **Web search** toggle under **Data sources**
* **For Cowork and the Code tab on managed computers**: add the [`disabledBuiltinTools`](/docs/third-party/claude-desktop/configuration#disabledbuiltintools) key to the [Claude Desktop policy](#deploy-the-claude-desktop-policy)

The `disabledBuiltinTools` key takes a list of tool names, written as a string:

> [tab] macOS
>
> Add the key to the profile for the `com.anthropic.claudefordesktop` preference domain:
>
> ```xml theme={null}
> <key>disabledBuiltinTools</key>
> <string>["WebSearch"]</string>
> ```

> [tab] Windows
>
> Add the value under `HKLM\SOFTWARE\Policies\Claude`:
>
> ```reg theme={null}
> "disabledBuiltinTools"="[\"WebSearch\"]"
> ```

After a member restarts Claude Desktop, Claude can't search the web in Cowork tasks or Code tab sessions on that computer.

> [!WARNING]
>
> If you deploy a `disabledBuiltinTools` value that Claude Desktop can't read as a list, Claude Desktop turns off every built-in tool.

## Confirm the HIPAA configuration in Claude Desktop

Run this check on one managed computer after the Primary Owner applies the HIPAA configuration.

**1. Ask an Owner to check that Cowork is on**

Applying the HIPAA configuration can turn Cowork off for your organization. Ask an Owner to go to [**Organization settings > Cowork**](https://claude.ai/admin-settings/cowork) and make sure the **Enable for your organization** toggle is on.

**2. Restart Claude Desktop**

Quit Claude Desktop and open it again.

**3. Check the account menu**

Confirm that the account menu shows a **HIPAA configured** label. For members without unified Claude, the title bar shows it too. On a Mac, open the sidebar to see the title bar's label.

**4. Check your monitoring events**

If your organization uses [Cowork monitoring](/docs/cowork/monitoring), run a Cowork task. Confirm that the events your collector receives contain no prompt text, model responses, or tool inputs.

The label is the same under either configuration, so it doesn't confirm that the unified one is applied. To confirm it, ask an Owner to go to [**Organization settings > Data and privacy**](https://claude.ai/admin-settings/data-privacy-controls) and look for a **Unified HIPAA configuration** row with a check mark. An organization can have the unified configuration even when that row doesn't show. If the row is missing, ask your Anthropic account team, or [Anthropic Support](https://support.claude.com) if you don't have one.

The [HIPAA feature availability table](https://support.claude.com/en/articles/8114513-business-associate-agreements-baa-for-commercial-customers) lists which Cowork features are off with the earlier (local mode) configuration applied, and which ones an Owner can turn back on. For the unified configuration, see [Unified Claude Coverage for HIPAA customers](https://support.claude.com/en/articles/17318731).

After unified Claude is on for a member, tasks they start in a conversation run in the cloud. If Cowork is also on for them, a new scheduled task, or a new task in an existing local project, can still run on their computer. To keep some members on Cowork (local mode), set their role to **Custom** and make sure every [custom role](https://support.claude.com/en/articles/13930452) they have includes Cowork and leaves out **Chat and Cowork unified**. A role on **All capabilities** or **All generally available** includes it. When an Owner turns on the **Chat and Cowork unified** toggle, the list of roles that opens selects the custom roles that can have it, so clear these members' roles before confirming.

> [!WARNING]
>
> Turning on unified Claude doesn't pause the cleanup on members' computers. Claude Desktop still permanently deletes Cowork (local mode) tasks that stay inactive for longer than [`cleanupPeriodDays`](#when-claude-desktop-deletes-cowork-tasks), which is 30 days by default. Before an Owner turns on unified Claude, ask members to copy any work they need out of their [task folders](#where-cowork-stores-data) to a location your records policy allows.

## Manage Cowork data on each computer

Cowork (local mode) stores task data on each member's computer. Securing and deleting that data is your organization's responsibility.

### Where Cowork stores data

Cowork keeps most of its data in the Claude Desktop data folder, which is in a different place on each operating system:

* **macOS**: `~/Library/Application Support/Claude`
* **Windows**: `%APPDATA%\Claude`, or `%LOCALAPPDATA%\Packages\Claude_pzs8sxrjxfjjc\LocalCache\Roaming\Claude` for the installer downloaded from Anthropic. Check both for a `local-agent-mode-sessions` folder

The table shows what each location holds, and whether Claude Desktop deletes it with the HIPAA configuration applied. It isn't a complete list of the files in the Claude Desktop data folder.

| Location | What it holds | Deleted automatically |
| :- | :- | :- |
| Task folders in `local-agent-mode-sessions`, in the Claude Desktop data folder | One folder per Cowork task, with the task's transcript, uploaded files, and outputs | Yes, [after `cleanupPeriodDays`](#when-claude-desktop-deletes-cowork-tasks), with one exception |
| Everything else in `local-agent-mode-sessions`, in the Claude Desktop data folder | Data that Cowork keeps between tasks, such as memory and plugins | No |
| `vm_bundles`, in the Claude Desktop data folder | The disk images of the virtual machine that runs shell commands | No |
| The Cowork files folder, `~/Claude` by default | Artifacts, scheduled tasks, and project files | No |
| Folders a member connects to a task | The member's own files, including any that Claude created or changed there | No |

On Windows, `~` means `%USERPROFILE%`.

To find a member's Cowork files folder, go to **Settings > Cowork** in Claude Desktop and read the path under **Cowork files**. Members can change the folder, and some computers use `~/Documents/Claude`.

### When Claude Desktop deletes Cowork tasks

You can set `cleanupPeriodDays` in Claude Code's [managed settings](https://code.claude.com/docs/en/hipaa-setup#deploy-managed-settings) to the number of days your records policy lets a computer keep Cowork tasks. The value must be a whole number of 1 or more. Without a managed value, Claude Desktop uses the value in the member's `~/.claude/settings.json`, or 30 days.

If your organization also uses [server-managed settings](https://code.claude.com/docs/en/server-managed-settings), have an Owner set `cleanupPeriodDays` there too. Claude Desktop reads server-managed settings for this check, and [uses one managed source at a time](https://code.claude.com/docs/en/managed-settings#how-claude-code-combines-managed-sources).

With the HIPAA configuration applied, Claude Desktop deletes Cowork tasks that have been inactive for longer than `cleanupPeriodDays`, including starred and archived ones. Running or opening a task counts as activity. Task folders for background sessions that Dispatch created stay until you delete them.

Claude Desktop checks for tasks to delete after it starts, and every six hours while it stays open. The check needs all of these conditions:

* **Claude Desktop is open**: a computer where nobody opens the app keeps its data
* **The member who owns the tasks is signed in**: after a member signs out, their tasks stay on the computer
* **The member is switched to your organization**: while a member stays switched to another organization, your organization's tasks stay on the computer
* **The computer is online**: an offline computer keeps its data
* **Claude Desktop can read `cleanupPeriodDays`**: if `managed-settings.json` can't be parsed, Claude Desktop skips the check and deletes nothing. The same happens when no managed value is set and the member's settings file can't be parsed or sets an invalid value

> [!WARNING]
>
> With the HIPAA configuration applied, ask members to copy any work they need out of their [task folders](#where-cowork-stores-data) before you give them access to Claude Code. That includes moving them from a **Chat** seat to a **Chat + Claude Code** seat. Afterwards, their computers can permanently delete Cowork (local mode) tasks that have been inactive for longer than `cleanupPeriodDays`, which is 30 days by default.

### Offboard a member

Removing a member from your organization doesn't delete Cowork data on their computer, and neither does signing out of Claude Desktop. To remove all of it, you can wipe the computer with your device management tool.

## Troubleshoot Cowork on a managed computer

Each entry in this section is headed by the message or symptom a member reports.

### Sandbox required but unavailable

On Windows, Cowork tasks fail with a message that starts "Sandbox required but unavailable" when Claude Code's managed settings set both `sandbox.enabled` and `sandbox.failIfUnavailable` to `true`.

Remove the `sandbox` block from the Claude Code managed settings that your Windows computers use, whether that's a `managed-settings.json` file or a registry policy. Cowork still runs shell commands in its own virtual machine.

### Update required

The computer runs a version of Claude Desktop older than the minimum required for the HIPAA configuration. See [Update Claude Desktop](#update-claude-desktop).

### This account is not approved by your enterprise admin

The member signed in with an account that isn't in the organization that `forceLoginOrgUUID` names. See [What each Claude Desktop key does](#what-each-claude-desktop-key-does).

### Sign-in is blocked by this device’s configuration

Claude Desktop can't read the `forceLoginOrgUUID` value in the Claude Desktop policy. Correct the value, deploy the policy again, and restart Claude Desktop. See [Deploy the Claude Desktop policy](#deploy-the-claude-desktop-policy).

### The HIPAA configured label is missing

Restart Claude Desktop, then open the account menu. Members who have unified Claude see the label only there. If the account menu doesn't show it, check these causes in order:

1. **The wrong organization**: confirm in the account menu that the member is signed in with their work account. If the menu lists more than one organization, confirm that your Claude Enterprise organization is selected
2. **The HIPAA configuration isn't applied yet**: ask the Primary Owner to check [**Organization settings > Data and privacy**](https://claude.ai/admin-settings/data-privacy-controls). To find out what that page shows after the configuration is applied, see [Unified Claude Coverage for HIPAA customers](https://support.claude.com/en/articles/17318731)

### Restrictions remain after a member switches organizations

Restart Claude Desktop. After Claude Desktop has run under the HIPAA configuration, it keeps some restrictions until it restarts, whichever organization the member switches to.

## Related resources

* [Set up Claude Code for a HIPAA-ready organization](https://code.claude.com/docs/en/hipaa-setup)
* [Cowork monitoring](/docs/cowork/monitoring)
* [Claude Code managed settings](https://code.claude.com/docs/en/managed-settings)