# Monitoring
Source: https://claude.com/docs/cowork/monitoring

Track Cowork usage and activity across your organization with OpenTelemetry

Track Cowork usage and activity across your organization by exporting events through [OpenTelemetry](https://opentelemetry.io/) (OTel). Cowork exports events via the OTel logs/events protocol, giving you visibility into user prompts, model responses, API requests, tool usage, and errors.

> [!NOTE]
>
> Monitoring is available for Team and Enterprise plans. For sessions that run on a user's computer, OTel monitoring requires Claude desktop app version 1.1.4173 or later.

See [Retrieve session transcripts](https://platform.claude.com/docs/en/manage-claude/compliance-sessions) in the Compliance API documentation to retrieve the transcripts of Cowork sessions on request. Requires an Enterprise plan.

## Setup

Configure monitoring from **Organization settings > Data and privacy**:

1. Go to **Organization settings > Data and privacy**

2. Under **Monitoring**, find the item for Cowork, such as **Cowork and Cowork in the cloud**

3. Configure the following fields:

   | Field | Description | Example |
   | - | - | - |
   | **OTLP endpoint** | Your OpenTelemetry collector URL. See [Collector requirements for cloud sessions](#collector-requirements-for-cloud-sessions). | `https://collector.example.com` |
   | **OTLP protocol** | Transport protocol | `http/json` or `http/protobuf` |
   | **OTLP headers** | Authentication headers for your collector | `Authorization=Bearer your-token` |
   | **Resource attributes** | OTel resource attributes attached to exported events | `deployment.environment=prod,team=platform` |
   | **Content capture** | Optional. Content that events carry in addition to metadata. See [Set content capture for your organization](#set-content-capture-for-your-organization). | **Tool inputs** |

4. Save your settings

5. Start a new Cowork session. Cowork loads settings when a session starts, so sessions that are already running can keep the old configuration.

> [!NOTE]
>
> By default, Cowork runs the OTel exporter on the user's device and sends events over that device's network connection. Make sure your collector is reachable from users' devices.
>
> You don't need to add your collector to the **Additional allowed domains** field in **Organization settings > Capabilities**. If sessions run in the Cowork VM and your organization restricts network egress, Cowork adds your collector's hostname to the session's allowlist for you.

### Collector requirements for cloud sessions

To receive events from Cowork sessions that run in the cloud, your collector must be reachable from the public internet, because those events come from Anthropic's servers. For these sessions, the URL you enter in the **OTLP endpoint** field in **Organization settings > Data and privacy** must also meet these requirements, among others:

* The URL starts with `https://`
* The URL has no username or password in it
* The URL uses a hostname, not an IP address
* The hostname uses only the letters a to z, digits, hyphens, and dots
* The hostname resolves in public DNS, and only to public IP addresses

If the URL doesn't meet these requirements, Cowork sessions that run in the cloud send no events to it. You can still save the settings, and sessions on users' devices can send events to that URL.

For cloud sessions, make your collector available on port 443, the port that an `https://` URL uses when it names no port. If the URL names another port, such as `:4318`, events from cloud sessions can fail to reach your collector. If your collector listens on another port, put a load balancer or reverse proxy that listens on port 443 in front of it. Then enter the URL of that load balancer or reverse proxy in the **OTLP endpoint** field in **Organization settings > Data and privacy**.

If a firewall in front of your collector filters requests by IP address, allow all of [Anthropic's outbound IP addresses](https://platform.claude.com/docs/en/api/ip-addresses#outbound-ip-addresses).

> [!WARNING]
>
> Because your collector is reachable from the public internet, configure it to require authentication. Use a credential that can only send events, and enter it as a header in the **OTLP headers** field in **Organization settings > Data and privacy**.

With customer-managed encryption keys (CMEK), cloud sessions send no events. See [What CMEK covers on Claude Enterprise](https://platform.claude.com/docs/en/manage-claude/cmek-coverage-claude-enterprise).

To find out whether events from cloud sessions carry content, see [Content capture settings by session type](#content-capture-settings-by-session-type).

## Content capture

Events can carry content, such as user prompt text, model response text, and tool inputs, in addition to metadata. You choose which content your collector receives with these settings:

* **Content capture**: checkboxes in **Organization settings > Data and privacy** that you set once for your organization
* **`otlpContentCapture`**: a [managed configuration key](/docs/third-party/claude-desktop/configuration#otlpcontentcapture), also called a device policy, that you deploy to each user's device. Cowork sessions that run on that device follow the key. Cowork sessions that run in the cloud and start from Claude Desktop on that device [can follow it too](#content-capture-settings-by-session-type). A chat in the [unified Claude experience](https://support.claude.com/en/articles/16761823-claude-cowork-and-chat-are-one-claude) follows the checkboxes and not the key.

Find the settings that a session follows under [Content capture settings by session type](#content-capture-settings-by-session-type), and what a change does to sessions that already started under [When a content capture change takes effect](#when-a-content-capture-change-takes-effect). To keep content out of events, see [Send metadata only](#send-metadata-only).

With neither setting, events carry metadata only on current versions of Claude Desktop, on the web, and in the mobile app. [Some older versions](#set-content-capture-on-a-device) of Claude Desktop send content.

Metadata includes `workspace.host_paths` and, on first-party deployments, `user.email`. Neither content capture setting controls them. See [Security and privacy](#security-and-privacy).

### Set content capture for your organization

To choose content for your organization, select the **Content capture** checkboxes. You need a role that can change **Data and privacy** settings, such as Owner.

> [!NOTE]
>
> The **Content capture** checkboxes aren't available to every organization yet. If your organization's settings don't show them, [set content capture on each device](#set-content-capture-on-a-device).

1. Go to **Organization settings > Data and privacy**
2. Under **Monitoring**, open the item for Cowork, such as **Cowork and Cowork in the cloud**
3. Under **Content capture**, select a checkbox for each kind of content that you want your collector to receive
4. Save your settings

The table shows what each checkbox adds.

| Checkbox | What it adds | Matching `otlpContentCapture` category |
| - | - | - |
| **User prompts** | User prompt text. Selecting this checkbox also selects **Claude's responses**, and once saved, clearing it leaves **Claude's responses** selected. | `userPrompts` |
| **Claude's responses** | Model response text | `assistantResponses` |
| **Tool inputs** | The [`toolDetails` content](#security-and-privacy), such as the arguments a tool was called with | `toolDetails` |
| **Full model API traffic** | The request and response bodies of calls to the model. The bodies include prompts, responses, tool inputs, and tool results, whichever other checkboxes you select. | `rawApiBodies` |

Cowork sessions that run on the user's computer carry the **Full model API traffic** content, and so do some Cowork sessions that run in the cloud. Don't count on it being present or absent in the cloud. Chats don't carry it.

**Content capture** shows a **Set by admin** badge once your organization has a saved selection. With no saved selection, the `otlpContentCapture` key alone decides for the Cowork sessions that [follow the key](#content-capture-settings-by-session-type).

### Set content capture on a device

To set the [`otlpContentCapture`](/docs/third-party/claude-desktop/configuration#otlpcontentcapture) key, deploy it with your device management tool to the [managed configuration location for each operating system](/docs/third-party/claude-desktop/configuration-format#how-keys-are-read). To list no content in the key, set `otlpContentCapture` to an empty list, written as the two characters `[]`. Claude Desktop reads an empty string as if the key weren't set. The key takes effect when Claude Desktop restarts.

The table shows what events carry on current versions of Claude Desktop, for a Cowork session that runs on the user's computer, when your organization has no saved [**Content capture**](#set-content-capture-for-your-organization) selection.

| `otlpContentCapture` on the device | Content that events carry |
| - | - |
| Not set | No content. Events carry metadata only |
| Set to a list of [categories](/docs/third-party/claude-desktop/telemetry-export#content-capture) | By default, the content in the listed categories, and model response text when `userPrompts` is listed |
| Set to an empty list, `[]` | No content. Events carry metadata only |

On first-party deployments, some older versions of Claude Desktop send user prompt text, model response text, and the [`toolDetails` content](#security-and-privacy) when the key isn't set.

### Content capture settings by session type

The table shows whether these kinds of session follow the [**Content capture**](#set-content-capture-for-your-organization) checkboxes, the [`otlpContentCapture`](#set-content-capture-on-a-device) key, or both.

| Session | Settings that the session follows |
| - | - |
| Cowork session that runs on the user's computer | The checkboxes and the key |
| Cowork session that runs in the cloud and starts from Claude Desktop | The checkboxes, and the key when Claude Desktop sends the key's list as the session starts. A session that starts without the list follows the checkboxes alone. |
| Cowork session that runs in the cloud and starts on the web or in the mobile app | The checkboxes |
| Chat in the [unified Claude experience](https://support.claude.com/en/articles/16761823-claude-cowork-and-chat-are-one-claude) | The checkboxes. A chat can carry the content that you select from its first message. |
| Scheduled task that runs in the cloud | The checkboxes and not the key, for a run that starts its own session. With no saved selection, that run carries metadata only. A run that continues an existing session carries what that session carries. |
| Session on a [third-party deployment](/docs/third-party/claude-desktop/overview) | The key |

Sessions that run in the cloud, and chats, send events only to a collector that meets the [collector requirements for cloud sessions](#collector-requirements-for-cloud-sessions).

A session that follows both combines them:

* **You set both**: events carry only the content that both include. For example, you select **User prompts** and **Tool inputs**, and a device's key lists only `toolDetails`. Cowork sessions that run on that device then carry tool inputs and no prompt text.
* **You set one**: events carry the content that it includes

When your saved selection includes a kind of content, don't rely on the key alone to hold that content back from a session that runs in the cloud. Save a [selection](#set-content-capture-for-your-organization) that leaves it out.

A saved selection counts as set even when every checkbox is clear. To save an empty selection when the checkboxes show and your organization has [none saved](#set-content-capture-for-your-organization), go to **Organization settings > Data and privacy**. Under **Monitoring**, click the **Save with none selected** button, which shows once your other changes are saved.

When you save a selection, include each category that your devices' keys list, or Cowork sessions from those devices carry less content than before. The key's `toolContent` category has no checkbox, so a saved selection leaves it out.

Each setting requires a minimum Claude Desktop version, and an earlier version ignores that setting:

* **The key, for a session that runs on the user's computer**: 1.15962.0
* **The key, for a session that runs in the cloud**: 1.22209.3
* **The checkboxes, for a session that runs on the user's computer**: 1.26832.0

In the unified Claude experience, some chats, including Incognito chats, send no events, so don't rely on events as a record of chats. For that, use the [Compliance API](https://platform.claude.com/docs/en/manage-claude/compliance-api), which requires an Enterprise plan.

### When a content capture change takes effect

* **Content capture checkboxes, new chats and sessions**: Cowork sessions follow the selection that is saved when they start, and chats can follow it too. A Cowork session that runs on the user's computer reads your selection when it starts, and carries no content if it can't read it.
* **Content capture checkboxes, chats and cloud sessions that already started**: a later save reaches a session or chat only after it next stops running, not while it stays in use. From then on it carries only content that your saved selection still includes. Clearing a checkbox removes that content, and selecting the checkbox again brings it back. To get content from a checkbox that was clear when a session or chat started, start a new one.
* **Content capture checkboxes, scheduled tasks in the cloud**: a save also applies to existing tasks, from the next run that starts its own session. If a user continues an earlier run's session, new events can carry content that you selected after that run. With **Full model API traffic** selected, those events can also carry the session's earlier prompts, responses, tool inputs, and tool results.
* **Content capture checkboxes, sessions on a user's computer that already started**: these sessions can keep the selection that they started with.
* **Clear**: the **Clear** button under **Monitoring** removes the collector settings and, if the checkboxes show, your selection. New chats, and new sessions in the cloud, then send no events. New Cowork sessions on a user's computer send none once Claude Desktop has loaded the change, and until then they can still send events to the removed collector. Chats, and sessions in the cloud, that are already running can keep sending events, with content, until they stop running, even to a collector that you save in the meantime. Cowork sessions that already started on a user's computer can keep sending events to the removed collector.
* **Collector settings saved again after Clear**: until you save a selection again, a Cowork session in the cloud that started while a checkbox was selected can carry that content again, even though every checkbox is clear. An empty selection, saved with the **Save with none selected** button, removes the content after the session next stops running.
* **`otlpContentCapture` key**: a change takes effect when Claude Desktop restarts. A change doesn't reach a Cowork session that already runs in the cloud.

### Send metadata only

To keep content out of events, use the [**Content capture**](#set-content-capture-for-your-organization) checkboxes and the [`otlpContentCapture`](#set-content-capture-on-a-device) key together:

* **Save an empty selection**: if your organization's settings show the checkboxes, go to **Organization settings > Data and privacy**, clear every **Content capture** checkbox and save. If they show the checkboxes and your organization has [no saved selection](#set-content-capture-for-your-organization), click the **Save with none selected** button instead. New chats, and new Cowork sessions that [follow the checkboxes](#content-capture-settings-by-session-type), then carry no content. Chats and sessions that already started [can carry content for longer](#when-a-content-capture-change-takes-effect).
* **Set the key to `[]`**: deploy `otlpContentCapture` with the value `[]` to each device. Cowork sessions that run on that device then carry no content.
* **Update Claude Desktop**: keep each device on version 1.26832.0 or later, which follows both settings. Versions before 1.15962.0 ignore both settings and can send content.

## Events

Cowork exports the following events to your OTel collector. Whether events include user prompt text, model response text, and tool inputs depends on your [content capture](#content-capture) settings.

The collector settings in [Setup](#setup) apply to these sessions:

* **Sessions on a user's computer**: every Cowork session that runs on a user's computer in Claude Desktop
* **Sessions in the cloud**: Cowork sessions that run in the cloud, and chats in the [unified Claude experience](https://support.claude.com/en/articles/16761823-claude-cowork-and-chat-are-one-claude), can also send events to the collector, if it meets the [collector requirements for cloud sessions](#collector-requirements-for-cloud-sessions). Under some compliance configurations, such as the HIPAA configuration, neither these sessions nor these chats send events.

The collector settings don't apply to Code tab sessions.

### Event correlation

When a user submits a prompt, Cowork may make multiple API calls and run several tools. The `prompt.id` attribute links all events back to the single prompt that triggered them.

| Attribute | Description |
| - | - |
| `prompt.id` | UUID v4 identifier linking all events produced while processing a single user prompt |
| `event.sequence` | Counter for ordering events that share an `event.timestamp` |

To trace all activity triggered by a single prompt, filter your events by a specific `prompt.id` value.

To order a session's events, sort by `event.timestamp` and use `event.sequence` to order events that share a timestamp. A session can stop running between prompts, for example when a task sits idle or Claude Desktop restarts. When the session resumes, it keeps its [`session.id`](#standard-attributes) and `event.sequence` starts over. A later event in the session can therefore carry a lower value than an earlier one, or repeat one.

On third-party deployments, you can additionally enable OpenTelemetry trace export with the [`otlpTracesEnabled`](/docs/third-party/claude-desktop/telemetry-export#traces-beta) setting (beta). When it is enabled, events emitted while a prompt is processed also carry `trace_id` and `span_id`, linking them to the session's trace spans for end-to-end correlation in your observability backend.

### Standard attributes

Events include these attributes:

| Attribute | Description |
| - | - |
| `session.id` | Unique session identifier |
| `organization.id` | Organization UUID |
| `user.account_uuid` | User's account UUID |
| `user.account_id` | Account ID in tagged format matching Anthropic admin APIs (for example, `user_01BWBeN28...`) |
| `user.id` | Anonymous device/installation identifier. The value [can change during a cloud session](#user-attributes-in-cloud-sessions). |
| `user.email` | User email. The attribute [can be absent in a cloud session](#user-attributes-in-cloud-sessions). |
| `workspace.host_paths` | Paths of the folders the user connected to the task (string array) |
| `terminal.type` | Terminal type (`non-interactive` for Cowork) |

> [!NOTE]
>
> The account attributes (`organization.id`, `user.account_uuid`, `user.account_id`, and `user.email`) appear on first-party deployments only. On [third-party deployments](/docs/third-party/claude-desktop/overview) these attributes are absent; instead, the export carries the signed-in user's identity as the `enduser.id` resource attribute, described under [User attribution](/docs/third-party/claude-desktop/telemetry-export#user-attribution). The `process.owner` resource attribute (the operating-system login name) is standard OpenTelemetry process metadata and is present on all deployments.

### User attributes in cloud sessions

In a session that runs in the cloud, `user.id` is a random value that isn't derived from the user's account or device. The value can change each time the session [stops running and resumes](#event-correlation), so one session's events can carry several `user.id` values.

`user.email` can be absent in a cloud session, for example when a scheduled task runs in the cloud. To group events from cloud sessions by user, use the [`user.account_uuid`](#standard-attributes) attribute.

### User prompt event

Logged when a user submits a prompt.

**Event name**: `user_prompt`

**Attributes**:

All [standard attributes](#standard-attributes), plus:

| Attribute | Description |
| - | - |
| `event.timestamp` | ISO 8601 timestamp |
| `event.sequence` | Counter for ordering events that share an `event.timestamp`, described under [Event correlation](#event-correlation) |
| `prompt_length` | Length of the prompt |
| `prompt` | Prompt content |

### Model response event

Logged when the model completes a response that includes text output. Requires Claude desktop app version 1.17377 or later.

Claude can also write to the user by calling a message tool, for example to show a code snippet in the middle of a task. If [model response text is captured](#content-capture), that message is logged as a separate event, with the text in `response` and a `tool_use_id` attribute. Otherwise the message has no model response event. The separate event requires Claude Desktop 18.19841.0 or later. For the names of the message tools, see [Assistant response event](https://code.claude.com/docs/en/monitoring-usage#assistant-response-event) in the Claude Code documentation.

**Event name**: `assistant_response`

**Attributes**:

All [standard attributes](#standard-attributes), plus:

| Attribute | Description |
| - | - |
| `event.timestamp` | ISO 8601 timestamp |
| `event.sequence` | Counter for ordering events that share an `event.timestamp`, described under [Event correlation](#event-correlation) |
| `model` | Model that produced the response |
| `request_id` | API request identifier |
| `response_length` | Length of the response |
| `response` | Model response text. Includes text output only; thinking content is excluded. Truncated to 60 KB. When model response capture is disabled, the value is the literal string `<REDACTED>`. |
| `tool_use_id` | Present when Claude sent the text by calling a message tool. The [tool result event](#tool-result-event) for that call has the same value. |

By default, model responses are captured when [content capture](#content-capture) includes `assistantResponses`, and also whenever user prompts are captured.

### Tool result event

Logged when a tool completes execution.

**Event name**: `tool_result`

**Attributes**:

All [standard attributes](#standard-attributes), plus:

| Attribute | Description |
| - | - |
| `event.timestamp` | ISO 8601 timestamp |
| `event.sequence` | Counter for ordering events that share an `event.timestamp`, described under [Event correlation](#event-correlation) |
| `tool_name` | Name of the tool. A tool from an MCP server, such as a connector, is recorded as the literal `mcp_tool`, unless it replaces a built-in tool such as `Bash` and takes that tool's name. |
| `tool_use_id` | Unique identifier for this tool call. To see how the call was approved, find the [tool decision event](#tool-decision-event) with the same value. |
| `success` | `"true"` or `"false"` |
| `duration_ms` | Execution time in milliseconds |
| `error` | Error message (if failed) |
| `tool_result_size_bytes` | Size of the tool result in bytes |
| `mcp_server_scope` | MCP server scope identifier (for MCP tools) |
| `tool_parameters` | JSON string containing tool-specific parameters, including `mcp_server_name` and `mcp_tool_name` for MCP tools. When [content capture](#content-capture) doesn't include `toolDetails`, this attribute, including those two names, can be absent. |
| `tool_input` | JSON-serialized tool arguments. Individual strings over 512 characters are truncated; entire string limited to \~4K characters. Applies to all tools including MCP tools. |

### API request event

Logged for each API request to Claude.

**Event name**: `api_request`

**Attributes**:

All [standard attributes](#standard-attributes), plus:

| Attribute | Description |
| - | - |
| `event.timestamp` | ISO 8601 timestamp |
| `event.sequence` | Counter for ordering events that share an `event.timestamp`, described under [Event correlation](#event-correlation) |
| `model` | Model used (e.g., `claude-sonnet-5`) |
| `cost_usd` | Estimated cost in USD |
| `duration_ms` | Request duration in milliseconds |
| `input_tokens` | Number of input tokens |
| `output_tokens` | Number of output tokens |
| `cache_read_tokens` | Number of tokens read from cache |
| `cache_creation_tokens` | Number of tokens used for cache creation |
| `cache_creation_5m_tokens` | Portion of `cache_creation_tokens` written with a 5-minute cache lifetime |
| `cache_creation_1h_tokens` | Portion of `cache_creation_tokens` written with a 1-hour cache lifetime |
| `speed` | `"fast"` or `"normal"` |

Claude Desktop 3.1623.0 and later send `cache_creation_5m_tokens` and `cache_creation_1h_tokens`. Both are `0` when the API response doesn't report the split, even when `cache_creation_tokens` is above zero. If your deployment uses an [LLM gateway](/docs/third-party/claude-desktop/gateway), confirm that the gateway returns the `cache_creation` object in each response's `usage`.

### API error event

Logged when an API request to Claude fails.

**Event name**: `api_error`

**Attributes**:

All [standard attributes](#standard-attributes), plus:

| Attribute | Description |
| - | - |
| `event.timestamp` | ISO 8601 timestamp |
| `event.sequence` | Counter for ordering events that share an `event.timestamp`, described under [Event correlation](#event-correlation) |
| `model` | Model used |
| `error` | Error message |
| `status_code` | HTTP status code as a string, or `"undefined"` for non-HTTP errors |
| `duration_ms` | Request duration in milliseconds |
| `attempt` | Attempt number (for retried requests) |
| `speed` | `"fast"` or `"normal"` |

### Tool decision event

Logged when a tool permission decision is made.

**Event name**: `tool_decision`

**Attributes**:

All [standard attributes](#standard-attributes), plus:

| Attribute | Description |
| - | - |
| `event.timestamp` | ISO 8601 timestamp |
| `event.sequence` | Counter for ordering events that share an `event.timestamp`, described under [Event correlation](#event-correlation) |
| `tool_name` | Name of the tool. A tool from an MCP server, such as a connector, is recorded as the literal `mcp_tool`, unless it replaces a built-in tool such as `Bash` and takes that tool's name. |
| `tool_use_id` | Unique identifier for this tool call. A [tool result event](#tool-result-event) for the same call has the same value. |
| `tool_source` | `"builtin"` for a built-in tool, or `"mcp"` or `"sdk_host_builtin_mcp"` for a tool from an MCP server |
| `decision` | Either `"accept"` or `"reject"` |
| `source` | Decision source. One of `"config"`, `"hook"`, `"user_permanent"`, `"user_temporary"`, `"user_abort"`, or `"user_reject"` |
| `permission_mode` | [Permission mode](https://code.claude.com/docs/en/permission-modes) active when the call's permission check began, such as `"default"` for **Manually approve**, `"auto"` for **Automatically approve**, or `"bypassPermissions"` for **Skip all approvals** |
| `classifier_verdict` | The [Auto mode](https://code.claude.com/docs/en/permission-modes#eliminate-prompts-with-auto-mode) classifier's verdict on the call, or why Cowork denies the call when the classifier gives no verdict |
| `classifier_category` | Built-in rule that the classifier names when it blocks the call, such as `"data_exfiltration"`. Sent when [content capture](#content-capture) includes `toolDetails`. |
| `request_id` | API request identifier of the model response that contained this tool call. Absent when that response has no request ID, or when no model response contained the call. |
| `tool_parameters` | JSON string containing tool-specific parameters, including `mcp_server_name` and `mcp_tool_name` for MCP tools. When [content capture](#content-capture) doesn't include `toolDetails`, this attribute, including those two names, can be absent. |

Cowork shows Auto mode as **Automatically approve**. An event has `classifier_verdict` when the Auto mode classifier decides the call, or when Cowork denies the call because the classifier gives no verdict. An event with `classifier_verdict` reports `source` as `"config"`. The attribute takes one of these values:

* `"allow"`: the classifier approves the call
* `"block"`: the classifier blocks the call. A check that fails partway through can also end as `"block"`.
* `"no_verdict"`: the classifier's check runs but gives no usable verdict, so Cowork denies the call
* `"unavailable"`: the check can't run or can't finish, for example because the request to the classifier fails, so Cowork denies the call

For what each `source` and `classifier_verdict` value covers, and for the Auto mode calls that have no `classifier_verdict`, see [Tool decision event](https://code.claude.com/docs/en/monitoring-usage#tool-decision-event) in the Claude Code documentation. Cowork tasks follow what that section says for Agent SDK sessions.

Claude Desktop 3.1623.0 and later send `permission_mode`, `classifier_verdict`, and `classifier_category`. Claude Desktop 4.16336.0 and later send `request_id`.

## Event analysis

The exported events support a range of analyses:

**Tool usage patterns**: Analyze tool result events to identify most frequently used tools, success rates, average execution times, and error patterns.

**Cost monitoring**: Track `cost_usd` from API request events to understand usage trends across users and teams. Group by `user.account_uuid` or `organization.id` for per-user or per-team breakdowns.

**Performance monitoring**: Track API request durations and tool execution times to identify performance bottlenecks.

> [!NOTE]
>
> Cost values from events are approximations. For official billing data, refer to your billing dashboard.

## Backend considerations

Your choice of logs backend determines the types of analyses you can perform:

* **Log aggregation systems** (e.g., Elasticsearch, Loki): Full-text search and log analysis
* **Columnar stores** (e.g., ClickHouse): Structured event analysis and complex queries
* **Observability platforms** (e.g., Honeycomb, Datadog): Advanced querying, visualization, and alerting

## Service information

All events are exported with the following resource attributes:

| Attribute | Description |
| - | - |
| `service.name` | `cowork` |
| `service.version` | Claude app version |
| `host.arch` | Host architecture (e.g., `arm64`) |
| `os.type` | Operating system type (e.g., `darwin`) |
| `os.version` | Operating system version string |
| `enduser.id` | The signed-in user's identity, on third-party deployments only. Controlled by the [`endUserAttribution`](/docs/third-party/claude-desktop/configuration#enduserattribution) setting; see [User attribution](/docs/third-party/claude-desktop/telemetry-export#user-attribution). |
| `process.owner` | Operating-system login name |

## Security and privacy

* Events are only exported when an admin configures the OTLP endpoint
* You choose which content events carry with your [content capture](#content-capture) settings. The [full category list](/docs/third-party/claude-desktop/telemetry#content-capture) has two more categories than these three:
  * `userPrompts`: user prompt text
  * `assistantResponses`: model response text
  * `toolDetails`: the arguments a tool was called with, in `tool_input` and `tool_parameters`, such as shell commands, file paths, URLs, and search patterns. It also covers the text of a failed tool's error message, in `error` on the [tool result event](#tool-result-event), and the classifier's rule name in `classifier_category` on the [tool decision event](#tool-decision-event)
* On Claude Desktop version 1.17377 or later, events that carry user prompt text also carry model response text by default, even when content capture doesn't include `assistantResponses`
* With neither content capture setting, current versions of Claude Desktop send metadata only. To keep content out of events, follow [Send metadata only](#send-metadata-only)
* Metadata includes `workspace.host_paths`, the paths of the folders a user connects to a task. Neither content capture setting controls this attribute, so events carry the paths even when the `otlpContentCapture` key is `[]`. If folder names can be sensitive, configure your telemetry backend to filter or redact it
* On first-party deployments, `user.email` is included in event attributes, so configure your telemetry backend to filter or redact it if this is a concern
* On third-party deployments, `user.email` is absent; the export identifies users with the `enduser.id` resource attribute, controlled by the [`endUserAttribution`](/docs/third-party/claude-desktop/configuration#enduserattribution) setting