# Claude Cowork and chat in one conversation
Source: https://claude.com/docs/cowork/overview

Use chat and Cowork in one conversation: give Claude multi-step tasks, create files, connect apps, and choose how much Claude checks with you.

In the unified Claude experience, chat and Claude Cowork share a single conversation, so you don't have to choose between them before beginning a task. Claude can answer a quick question, as it does in chat, or take on more complex, multi-step work such as research, reports, spreadsheets, and presentations, and return that work to you as finished files you can edit.

The unified Claude experience is available on [Pro, Max, and Ultra plans](https://claude.com/pricing) on [web](https://claude.ai), [desktop](https://claude.com/download), and [mobile](https://claude.com/download), and on [Team](https://support.claude.com/en/articles/9266767-what-is-the-team-plan) and [Enterprise](https://support.claude.com/en/articles/9797531-what-is-the-enterprise-plan) plans where **Chat and Cowork unified** is turned on.

> [!NOTE]
>
> These cases are covered on other pages:
>
> * **Using Chat and Cowork as separate options**: see [Get started with Cowork (Legacy)](/docs/cowork/get-started-legacy)
> * **Enabling unified Claude for a Team organization**: see [Set up and manage the new unified Claude experience for your Team organization](https://support.claude.com/en/articles/18342806-set-up-and-manage-the-new-unified-claude-experience-for-your-team-organization)
> * **Enabling unified Claude for an Enterprise organization**: see [Set up and manage the new unified Claude experience for your Enterprise organization](https://support.claude.com/en/articles/17444462-set-up-and-manage-the-new-unified-claude-experience-for-your-enterprise-organization)
> * **Using Claude Desktop on a third-party platform**: see [Unified Claude in Claude Desktop on 3P](/docs/third-party/claude-desktop/unified-claude)

## How to tell whether you have unified Claude

After opening Claude, you can tell whether you're in the unified experience by whether the message box shows **Chat** and **Cowork** options. If both options are available, the unified experience hasn't been enabled for your account yet. Even accounts on the same plan can differ, and on Enterprise plans, access can also depend on your role. On Team and Enterprise plans, ask an [Owner](https://support.claude.com/en/articles/9267276-roles-and-permissions) whether **Chat and Cowork unified** is turned on for you.

Until you have the unified experience, keep using chat and Cowork separately. See [Get started with Cowork (Legacy)](/docs/cowork/get-started-legacy) to start a Cowork session, or [Manage Cowork on Team and Enterprise plans (Legacy)](/docs/cowork/team-enterprise-legacy) if you manage an organization.

> [!NOTE]
>
> Organizations that use zero data retention (ZDR) can't have the unified experience enabled. With [customer-managed encryption keys (CMEK)](https://support.claude.com/en/articles/15505325-what-are-customer-managed-encryption-keys-cmek), it's off until an Owner or Primary Owner turns it on. On February 1, 2027, it turns on by default unless an Owner or Primary Owner selects **Keep disabled** in [**Organization settings > Capabilities**](https://claude.ai/admin-settings/capabilities) before then. This date doesn't apply to organizations that also use a HIPAA-ready configuration or zero data retention (ZDR). If your organization has enabled HIPAA, see [Unified Claude coverage for HIPAA customers](https://support.claude.com/en/articles/17318731-unified-claude-coverage-for-hipaa-customers).

On Pro, Max, and Ultra plans, there are no settings to enable. Your chats, tasks, projects, and settings come with you when your account moves to the unified experience. On these plans, once you're in the unified experience, you can't switch back to separate **Chat** and **Cowork** options.

## Write your request

Open Claude and describe what you need in the message box. Include these details in your request:

* **Your desired outcome**: what you want to end up with, like "a one-page summary" or "a spreadsheet with a tab for each region"
* **The format**: how you want the result delivered, like a Word document, a slide deck, or a message you can paste into Slack
* **Inputs Claude will need**: the files, links, or apps Claude should work from

## Tasks you can give Claude

Describe the outcome you want in a conversation, and Claude uses the tools that the work needs.

### Give Claude a multi-step task

Give Claude a task and it works through the steps on its own, such as searching the web, reading your files, running code, and putting the results together. You don't need to break the work into steps, and you can have several tasks running at the same time.

For example, you can attach your notes and ask "Go through these five interview notes and pull out the top themes, with a quote for each." Claude reads all five and replies with a list of themes, each backed by a quote from the notes.

### Leave a task running

More involved tasks keep running in the cloud if you close your laptop or leave the page. Come back when the task is done, and the result is in the conversation. Tasks that require files or apps on your computer need [Claude Desktop](https://claude.com/download) to remain open.

For example, you can ask "Research the top project management tools for small teams and write up a comparison. I'll check back later." Claude keeps researching after you leave, and the written comparison is in the conversation when you return.

### Create files to download

Claude can create documents, spreadsheets with working formulas, and presentations you can open in PowerPoint. The files appear alongside the conversation, where you can download them or ask Claude for changes. See [Create and edit files with Claude](https://support.claude.com/en/articles/12111783-create-and-edit-files-with-claude) for the file types Claude can create.

For example, you can ask "Turn this analysis into a 10-slide PowerPoint deck I can present on Monday." Claude builds the slides from your analysis and gives you a file to open in PowerPoint.

### Create designs, decks, and docs to share

Claude can build charts, diagrams, and [interactive visuals](https://support.claude.com/en/articles/13979539) in the conversation. You can also ask for a design, deck, or doc to share with others:

* [**Claude Design**](https://support.claude.com/en/articles/14604416-get-started-with-claude-design): visuals, mockups, prototypes, and one-pagers
* **Claude Slides**: presentations you can edit and present in Claude, or export to PowerPoint or PDF
* [**Claude Docs**](https://support.claude.com/en/articles/16923645-get-started-with-claude-docs): documents you write with Claude and your team in real time

Edit the result yourself or tell Claude what to change, then share it by link or export it. See [What are artifacts and how do I use them?](https://support.claude.com/en/articles/17153992-what-are-artifacts-and-how-do-i-use-them) for how to edit and export each type.

For example, you can ask "Make a one-page visual summary of this launch plan." Claude lays out the plan on a single page for you to review before you share it.

### Use the apps you've connected

Apps you've connected, such as [Google Drive](/docs/connectors/google/drive), [Gmail](/docs/connectors/google/gmail), [Microsoft 365](/docs/connectors/microsoft/365), or [Slack](/docs/connectors/slack), are available to Claude during a task, so it can look up the files and messages it needs. Connect apps in [**Customize > Connectors**](https://claude.ai/customize/connectors), or in **Plugins** or **Explore** if your sidebar shows one of those instead. See [Get started with connectors](/docs/connectors/getting-started) for the steps to connect or disconnect an app.

For example, once Google Drive is connected, you can ask "Find last quarter's board deck in my Drive and summarize its main points." Claude searches your Drive for the deck and replies with the summary.

### Work on the web and on your computer

Claude can work with your files, browser, and apps in these ways:

* **Files and folders**: in Claude Desktop, give Claude access to a folder on your computer so it can read, organize, and create files there. See [Use Cowork on web, desktop, and mobile](/docs/cowork/surfaces) for where tasks run.
* **Browsing**: Claude can open sites, read pages, click, and fill in forms, using the browser built into Claude Desktop or your own Chrome browser through [Claude in Chrome](https://support.claude.com/en/articles/12012173-get-started-with-claude-in-chrome). See [Use the built-in browser](/docs/cowork/built-in-browser) for how to browse from the desktop app.
* **Computer use**: on Pro, Max, and Ultra plans, Claude can use apps on your computer directly by clicking, typing, and navigating your screen. On Team and Enterprise plans, computer use is in beta for some organizations and works once an Owner turns it on. See [Let Claude use your computer in Cowork](https://support.claude.com/en/articles/14128542) for the setup steps.

> [!NOTE]
>
> Claude reaches your local files, the built-in browser, and computer use only while Claude Desktop is open. By default, Claude asks before permanently deleting files in folders you've connected. That protection doesn't cover computer use or the files a task keeps for itself, in the cloud or on your computer.

For example, once Claude has access to the folder, you can ask "Organize my Downloads folder by file type and date." Claude sorts the files on your computer, so you see the result in the folder itself.

### Schedule recurring work

Ask Claude to run a task on a schedule. Scheduled tasks can run in the cloud, so they keep going when your computer is off. To edit one on the web or in Claude Desktop, select **Scheduled** in the left sidebar or under **Explore**, or go to [claude.ai/scheduled-task](https://claude.ai/scheduled-task). Then open the task. See [Schedule recurring tasks](/docs/cowork/scheduled-tasks) for how to create and manage them.

For example, once Slack is connected, you can ask "Every weekday at 8 AM, summarize new messages in my team's Slack channels." Claude runs the task each weekday morning and writes a new summary each time.

### Follow a task from your phone

A task you start on web or desktop also shows up in Claude Mobile for [iOS](https://support.claude.com/en/articles/9266462-install-claude-for-ios) and [Android](https://support.claude.com/en/articles/9612887-install-claude-for-android), so you can check its progress, answer questions from Claude, and redirect the work. You can also start a task from your phone, and Claude keeps working in the cloud.

### Add skills and plugins

* **Skills**: write down how you like a task done, and Claude follows those steps whenever the task comes up. See [Skills](/docs/skills/overview) for more information about finding and using skills, and [Create custom skills](/docs/skills/how-to) to write your own.
* **Plugins**: add plugins that bundle skills and connectors for your role. See [Plugins](/docs/plugins/overview) for more information about installing and using plugins, and [Create a plugin with Claude](/docs/plugins/create-with-claude) to build your own.

Use a skill for steps that apply to one kind of task, such as formatting a weekly report. For preferences that should apply to every conversation, such as tone, use **Instructions for Claude** instead. See [Find features and settings that moved in unified Claude](#find-features-and-settings-that-moved-in-unified-claude) for where to set them.

You manage connectors, skills, and plugins from [**Customize**](https://claude.ai/customize) in the sidebar, or from **Plugins** or **Explore** if your sidebar shows one of those instead. Cowork loads the ones enabled for your claude.ai account, synced at session start, and doesn't read the [Claude Code](https://code.claude.com/docs/en/skills) CLI's `~/.claude` directory on your machine. To use a skill or plugin that exists only in `~/.claude`, add it in [**Customize**](https://claude.ai/customize), **Plugins**, or **Explore**.

## Choose how much Claude checks with you

**Permission mode** controls when Claude asks you before it acts. To change it on web or desktop, click **Manual** or **Auto** at the bottom of the message box. On iOS and Android, tap **+**, then **Permission**, which may be under **More**. Choose one of these modes:

* **Auto**: Claude keeps working without stopping to ask about each step, and automated safety checks run before it takes most actions. Connector tools set to **Needs approval** can run without asking unless a check flags the action. Auto can be the default on Pro, Max, Ultra, and Team plans, so check the setting before you start.
* **Manual**: Claude asks before using new tools or opening new sites. Connector tools you've set to **Always allow** can still run without asking. Manual is the default on Enterprise plans, except in the Cowork side panel in Chrome.

In Cowork, the mobile apps, and admin settings, these modes are named **Automatically approve** and **Manually approve**.

> [!NOTE]
>
> On Team and Enterprise plans, an admin can turn off Auto for your organization. When Auto is off, you can't choose it.

You can change the setting at any time, and you can stop or redirect Claude while it works. The setting applies to the whole conversation. If you last chose Manual in a browser or app, new conversations there keep starting in Manual. If you haven't chosen a mode, new conversations start in the default. For work with real consequences, like sending messages on your behalf or changing important files, watch the task and review what Claude does. Check [Use Cowork safely](/docs/cowork/safety) for more information about the risks and how to reduce them.

You can also set a connector tool to **Always ask** on the connector's **Permissions** tab. Once this setting is enabled, Claude is built to ask before each use of the tool. Not every account has this option, and on Team and Enterprise plans, your organization's settings come first. See [Have Claude always ask before using a connector tool](/docs/cowork/safety#have-claude-always-ask-before-using-a-connector-tool) for the steps and exceptions.

## Find features and settings that moved in unified Claude

Cowork's features are available from any conversation, apart from the [limits of the unified Claude experience](#limits-of-the-unified-claude-experience). If you used Cowork before, your connectors, skills, artifacts, and files also carry over. Your Cowork tasks open as they did before, so you can continue them.

> [!NOTE]
>
> On Enterprise plans, tasks that ran on your computer need the **Cowork** setting on for your role and your organization. If your admin turns **Cowork** off for your role or your organization, those tasks open read-only.

Look for your work and settings in these places:

* **Chats and Cowork tasks**: together in [**Recents**](https://claude.ai/chats)
* [**Projects**](https://support.claude.com/en/articles/9517075-what-are-projects): these work in every conversation. When a project moves from your computer to your Claude account, a copy of its memory goes too, if memory is on. See [Local projects moved to your Claude account](https://support.claude.com/en/articles/14116274-organize-your-tasks-with-projects-in-claude-cowork#h_6a11f1ee1d) for what stays on your computer.
* [**Memory**](https://support.claude.com/en/articles/11817273-use-claude-s-chat-search-and-memory-to-build-on-previous-context): Claude uses memory from your chats in the tasks it works on for you. Memory from Cowork tasks that ran only on your computer stays with those tasks.
* **Instructions**: set preferences that apply to every conversation in **Instructions for Claude**, under **Settings > Your Claude**. Cowork's **Global instructions** are part of this setting, so check that your instructions are what you want.
* **Web search**: Claude searches the web when it helps, and there's no toggle to turn on. On Team and Enterprise plans, an Owner can turn web search off for your organization.
* [**Research**](https://support.claude.com/en/articles/11088861-use-research-on-claude): type `/deep-research` in the message box, or click the **+** button below the message box and choose **Research**
* **Files**: in Claude Desktop, the folder Cowork saved its work to is still there. Look for **Storage folder** in **Settings**. Folders you gave Cowork access to are listed under **Trusted folders**.
* **Model picker and Code tab**: in the same places as before

## Usage limits in unified Claude

Everything you do with Claude counts toward your plan's usage limits. Longer tasks that search the web, run code, or create files generally consume more usage than a quick question. While accounts are moving to the unified experience, usage may be measured slightly differently for accounts that have it and accounts that don't.

You can check your usage in [**Settings > Usage**](https://claude.ai/settings/usage), and see [Usage limit best practices](https://support.claude.com/en/articles/9797557) for ways to use less of it. If you manage an organization, check [Monitoring](/docs/cowork/monitoring) to export Cowork activity, or [View usage analytics](https://support.claude.com/en/articles/12883420-view-usage-analytics-for-team-and-enterprise-plans) for usage across your members.

## Limits of the unified Claude experience

These features work differently or aren't available in the unified experience:

* **Add from GitHub** isn't supported.
* **Branching** a conversation from an earlier point isn't available.
* [**Incognito chats**](https://support.claude.com/en/articles/12260368-use-incognito-chats) still work, but Claude can't create files or run code in them.
* **Search** doesn't include older Cowork tasks. It covers your chats and new conversations, and you can still find older tasks by name in [**Recents**](https://claude.ai/chats). If you have the new look, you can find them in **Library**.
* **Dispatch** has been retired. Learn more in [What happened to Dispatch in Claude Cowork](https://support.claude.com/en/articles/13947068).

## Next steps

* [Get started with connectors](/docs/connectors/getting-started): connect your first app
* [Skills](/docs/skills/overview): find and turn on skills
* [Plugins](/docs/plugins/overview): install a plugin for your role
* [Use Cowork safely](/docs/cowork/safety): review the risks before you give Claude access to files or apps