# Schedule recurring tasks
Source: https://claude.com/docs/cowork/scheduled-tasks

Have Claude run a task on a schedule or on demand, in the cloud or on your computer, and manage the tasks you've set up.

You can describe recurring work once and have Claude deliver it on a schedule, such as a morning briefing or a Friday report. Scheduled tasks can run in the cloud, so they keep going when your computer is off. You can also run one on demand.

## Availability

Scheduled tasks are available on all [paid plans](https://claude.com/pricing) (Pro, Max, Ultra, Team, and Enterprise).

> [!NOTE]
>
> **Legacy:** If your message box shows **Chat** and **Cowork**, scheduled tasks on web and mobile are in beta on Team plans. On Enterprise plans, an owner needs to enable Cowork there first.

## What scheduled tasks can do

Scheduled tasks have access to connected tools, skills, and installed plugins. Common uses include:

* **Daily briefings**: Summarize the past 24 hours of messages, emails, or calendar events from [apps you've connected](/docs/connectors/getting-started), such as Slack or Gmail.
* **Weekly reports**: Compile data from Google Drive, spreadsheets, or connected tools into a formatted summary.
* **Recurring research**: Track topics, competitors, or industry news on a regular cadence.
* **File organization**: Periodically sort, clean up, or process files in a folder you choose.
* **Team updates**: Generate status updates or standup summaries from project management tools you've connected.

## Create a scheduled task

In any conversation, describe the task and how often it should run. For example:

> *Every Monday at 9 AM, summarize last week's messages in my team's Slack channels.*

Claude may ask about the details first. If you're asked to confirm, review the task name, schedule, and instructions, then select **Schedule**. You'll get a new summary each Monday.

> [!NOTE]
>
> **Legacy:** If your message box shows **Chat** and **Cowork**, select **Scheduled** in the left sidebar, then **New task > Create with Claude**.

To fill in the details yourself:

1. Select **Scheduled** in the left sidebar or under **Explore**. If you don't see it, go to [claude.ai/scheduled-task](https://claude.ai/scheduled-task).
2. Select **New task > Set up manually**.
3. Enter these details:
   * Task name
   * The prompt describing what your task does
   * The approval mode
   * How frequently the task runs (such as hourly, daily, weekly, on weekdays, or manually)
   * The model you want to use (optional)
   * Which folder Claude should work in (optional)
4. Save the task.

If you pick a folder, **Require this computer** turns on, and the task runs only while your computer is awake and Claude Desktop is open. If Claude Desktop doesn't offer that option, ask an admin to turn on **Computer access**.

## Choose how a task handles approvals

Tasks that Claude creates for you start in Auto if your organization allows it. Their runs use tools without asking first ([changelog, October 1](/docs/cowork/changelog#v2-19675-0)). To switch to Manual, edit the task.

Some scheduled tasks can run in **Skip all approvals**. In that mode, Claude asks before using a connector tool you've set to **Always ask**. For most other actions, it doesn't pause to ask, and nothing checks them automatically.

> [!NOTE]
>
> **Legacy:** If your message box shows **Chat** and **Cowork**, Manual is **Manually approve** and Auto is **Automatically approve**.

Before you schedule a task, check the connector tools it needs. If you've set a connector tool to **Always ask**, or your organization requires approval for it, a scheduled task that uses it may wait for your answer or finish without the tool. When your organization requires approval for a tool, you can't allow it for all scheduled runs. Check [Have Claude always ask before using a connector tool](/docs/cowork/safety#have-claude-always-ask-before-using-a-connector-tool) for the steps.

If a site shows a CAPTCHA, a scheduled task may wait for your answer or finish without that site.

> [!WARNING]
>
> Scheduled tasks run when you're not watching. Don't schedule tasks that access sensitive files, send messages on your behalf, make purchases, or take other actions that are difficult to undo. Check [Use Cowork safely](/docs/cowork/safety) for more best practices.

## Where tasks run

Each scheduled task runs as its own session, and you can review the results like any other task. Tasks can run in these places:

* **In the cloud**: the task runs on schedule even if your computer is asleep or Claude Desktop is closed. It works with your connectors and the files saved to your Claude account.
* **With your computer**: a task that uses a folder or has **Require this computer** on runs only while your computer is awake and Claude Desktop is open.

### Move tasks to the cloud

If a task is saved on your computer, Claude Desktop can move it to the cloud automatically while the app is open. To move one yourself, open the task's menu and select **Move to cloud**. A task that uses a folder still needs your computer after it moves.

> [!WARNING]
>
> After a task moves, its runs can read, change, and run commands on files in the task's folders without waiting for anyone's approval, whatever the task's permission mode. They delete files there only after a person approves.

Some tasks stay where they are, such as ones that run more than once an hour or use a project saved on your computer.

If your tasks don't move on a Team or Enterprise plan, ask an admin to check that **Scheduled tasks** is enabled, along with **Chat and Cowork unified** or **Cowork in the cloud**. A custom role needs the same access.

> [!NOTE]
>
> **Legacy:** Scheduled tasks you created in Dispatch that are still on your computer stop running when Dispatch turns off for your account. Tasks that already moved to the cloud keep running, so check your scheduled tasks before you set one up again. Check [What happened to Dispatch in Claude Cowork](https://support.claude.com/en/articles/13947068) for what you can keep.

## Tools a task can use

A cloud task you create from a conversation can use the connectors on your account, except any tools you turned off in that conversation. Each run starts fresh, so put everything the task needs in its instructions.

These limits apply:

* **Web pages**: in Manual, a scheduled run can fetch a page only if its address is in the instructions or comes from a search or an earlier fetch ([changelog, October 27](/docs/cowork/changelog#v4-29-0)).
* **Tools that need a person**: if a connector marks a tool this way, scheduled tasks go on without it ([changelog, October 22](/docs/cowork/changelog#v3-6556-1)).
* **Personal Finance**: scheduled tasks can't use your linked accounts. Check [Use Personal Finance in Claude](https://support.claude.com/en/articles/18185620-use-personal-finance-with-claude) for details.

## Manage your scheduled tasks

Select **Scheduled** in the left sidebar or under **Explore**, or go to [claude.ai/scheduled-task](https://claude.ai/scheduled-task). From there you can:

* View all the scheduled tasks you've created
* Review upcoming and past runs
* Open a task to edit its instructions, cadence, or approval mode (on the web and in Claude Desktop, if your account has modes to choose from)
* Pause a task, or resume a paused one
* Run a task on demand
* Delete a task

> [!NOTE]
>
> Deleting a scheduled task may also remove the sessions it started, so save any results you want to keep first ([changelog, November 17](/docs/cowork/changelog#v6-6395-0)).

On Team and Enterprise plans, admins control access to Cowork. Check [Manage Cowork on Team and Enterprise plans (Legacy)](/docs/cowork/team-enterprise-legacy) for the settings.