# Use Cowork on web, desktop, and mobile
Source: https://claude.com/docs/cowork/surfaces

Start a Cowork task on one device and pick it up on another, and check which features work on desktop, web, and mobile.

With Claude, you can move between devices and pick up your work where you left off. For example, you can start a Cowork task on your phone and finish it at your desk. Because your conversations and files are saved to your Claude account, they're available in a browser, Claude Desktop, and the mobile app.

## Where you can use Cowork

Cowork is available on [Pro, Max, Ultra, Team, and Enterprise plans](https://claude.com/pricing). If your message box has no separate Chat and Cowork options, the [two are combined](/docs/cowork/overview) and this page applies to every conversation. You can use it in these places:

* **Claude Desktop for macOS, Windows, and Linux (beta)**: [download or update the app](https://claude.com/download).
* **Web and mobile**: go to [claude.ai](https://claude.ai), or open the Claude app for iOS or Android.
* **Claude in Chrome side panel**: click the Claude icon in your toolbar. On Enterprise plans, an owner needs to enable Claude in Chrome and Cowork in the cloud. Check [Claude in Chrome admin controls](https://support.claude.com/en/articles/13065128) for the steps.

> [!NOTE]
>
> **Legacy:** If your message box shows **Chat** and **Cowork**, using Cowork on the web and mobile is in beta on Team plans. On Enterprise plans, an owner needs to turn on **Cowork in the cloud** first.

## Start a task

You can describe your task in any conversation. It starts as a chat and moves to the cloud when the task needs to run code or work with files.

> [!NOTE]
>
> **Legacy:** If your message box shows **Chat** and **Cowork**, select **Cowork** first. The Chrome side panel skips this step.

To have a conversation without using or adding to your memory, turn off **Memory** in the **+** menu before you start.

## Switch devices during a task

You don't need to stop a task to switch devices:

1. Start a task on any device.
2. Open the same conversation on another one to check progress, answer questions, or redirect the work.
3. Pick up the finished output wherever you are.

For example, ask about a dashboard in the Chrome side panel, then open the conversation on desktop to work with the downloaded files. When a task finishes or needs your input, you get a notification on your phone.

## Compare devices

| Feature | Desktop | Web | Mobile |
| - | - | - | - |
| Start, steer, and review tasks | ✅ | ✅ | ✅ |
| Resume a conversation from another device | ✅ | ✅ | ✅ |
| Connectors | ✅ | ✅ | ✅ |
| Skills and plugins | ✅ | ✅ | ✅ |
| Preview files Claude creates | ✅ | ✅ | ✅ |
| Scheduled tasks | ✅ | ✅ | ✅ |
| Projects | ✅ | ✅ | ✅ |
| Live artifacts (created before August 19, 2026) | ✅ | | |
| Artifacts (created August 19, 2026 or later) | ✅ | ✅ | ✅ |
| Local file access | ✅ | ✅\* | ✅\* |
| Browser use | ✅ | ✅\* | ✅\* |
| Computer use | ✅ | ✅\* | ✅\* |

\*Works through Claude Desktop, which has to be open on your computer. Claude in Chrome can work with the app closed.

> [!NOTE]
>
> This table covers tasks that run in the cloud. A task that stayed on your computer shows a banner saying it runs only there, so keep working on it in Claude Desktop.

These features have limits the table doesn't show:

* **Computer use**: works on macOS and Windows, not Linux, and is available on Pro, Max, and Ultra plans. On Team and Enterprise plans, it's in beta and works once an owner turns it on. Some of these organizations don't have it. Check [Let Claude use your computer in Cowork](https://support.claude.com/en/articles/14128542) for setup.
* **Projects**: if you created a project from a folder on your computer, it moves to your Claude account automatically. The files themselves aren't uploaded. Check [Organize your tasks with projects in Claude Cowork](https://support.claude.com/en/articles/14116274) for what moves.
* **Artifacts**: check [Use live artifacts in Claude Cowork](https://support.claude.com/en/articles/14729249) for how the older kind works.
* [**Incognito chats**](https://support.claude.com/en/articles/12260368-use-incognito-chats): if you have the unified Claude experience, Claude can't create files or run code in them.

> [!NOTE]
>
> **Legacy:** If your message box shows **Chat** and **Cowork**, two limits apply on Team and Enterprise plans. A project tied to a local folder supports Cowork sessions on desktop only, and computer use doesn't work in tasks started with the **Cowork** option.

## What needs Claude Desktop open

Cloud tasks that you've started can keep running when you close your laptop, but Claude needs the desktop app to reach things on your computer:

* **Local files**: Claude reads and writes files in folders you've connected on your computer. A session in the cloud reaches these files only while the desktop app is open, only for folders you've connected, and with the permissions you've already set.
* **Local connectors**: this includes plugins that use them.
* **Browser use**: the built-in browser needs the app open, but Claude in Chrome can work without it. Check [Use the built-in browser](/docs/cowork/built-in-browser) for how to choose.
* **Computer use**: Claude clicks, types, and navigates your screen directly.

If the app is closed, the task keeps running but can't reach your local files.

## Tasks that stayed on your computer

Where chat and Cowork are combined, tasks you start in a conversation run in the cloud on every device. There's no setting to choose where a task runs on Pro, Max, and Ultra plans. Earlier tasks that ran on your computer stay there so you can finish them. On Enterprise plans, they open read-only if an admin turns off Cowork for your role or organization. To save a transcript before then, type `/export` in the task.

Your folders stay on your computer. Claude reaches only the folders you've connected, through the desktop app, and only while it's open. Computer use, desktop extensions, and local MCP servers aren't limited to those folders. When a task needs a file in the cloud, Claude fetches a copy of just that file. On Pro, Max, and Ultra plans, when you delete a session, the copies Claude fetched are deleted too, per our [data retention practices](https://privacy.claude.com/en/articles/10023548-how-long-do-you-store-my-data). On those plans, whether your conversations are used to improve Claude follows the **Help improve our AI models** setting in [**Settings > Privacy**](https://claude.ai/settings/data-privacy-controls).

For new tasks that run only on your computer, use Claude Code in the desktop app. To bring a Cowork task with you:

1. Open the task and select **Download task data**.
2. Unzip the download and open the folder in Claude Code.
3. Run `/port-task-data` to pick up with your context.

If the Claude Desktop home shows a card about these tasks, you can keep a copy of everything by selecting **Export Cowork data**.

> [!NOTE]
>
> **Legacy:** On Team and Enterprise plans with separate **Chat** and **Cowork** options, sessions can run in the cloud or on a member's computer. Check [Manage Cowork on Team and Enterprise plans (Legacy)](/docs/cowork/team-enterprise-legacy) for the settings.

## Next steps

* Check [Use Cowork safely](/docs/cowork/safety) to limit what Claude can reach
* Check [Schedule recurring tasks](/docs/cowork/scheduled-tasks) to run work with no device online