# Manage Cowork on Team and Enterprise plans (Legacy)
Source: https://claude.com/docs/cowork/team-enterprise-legacy

Turn Cowork on or off where Chat and Cowork are separate options, choose where tasks run, and set approvals, browser access, and monitoring.

On a [Team or Enterprise plan](https://claude.com/pricing), owners decide who can use Cowork, where its tasks run, and which actions need approval. This page is for owners whose members still see **Chat** and **Cowork** as separate options.

> [!NOTE]
>
> If your organization has **Chat and Cowork unified** turned on, use the setup article for your plan instead:
>
> * [Set up and manage the new unified Claude experience for your Team organization](https://support.claude.com/en/articles/18342806)
> * [Set up and manage the new unified Claude experience for your Enterprise organization](https://support.claude.com/en/articles/17444462)

## Where Cowork runs

On Team and Enterprise plans, Cowork sessions can run in two places:

* **Sessions in the cloud**: Running Cowork in the cloud lets members run tasks on Anthropic's infrastructure instead of their own machines. This means work continues across desktop, web, and mobile and scheduled tasks run when the laptop closes and no device is online.
* **Local sessions**: Claude's work runs on the user's computer, with code in an isolated virtual machine.

Check [Use Cowork on web, desktop, and mobile](/docs/cowork/surfaces) for what members can use on each device.

## Turn Cowork on or off

Cowork is on by default. In organizations that have enabled HIPAA, Cowork is off by default.

1. Sign in to Claude as an Owner or Primary Owner.
2. Go to [**Organization settings > Cowork**](https://claude.ai/admin-settings/cowork).
3. Under **Cowork**, turn **Enable for your organization** on or off.

This setting applies to your whole organization. On Enterprise plans, you can use groups and custom roles to enable Cowork for specific teams. Check [Manage custom roles on Enterprise plans](https://support.claude.com/en/articles/13930452) for the steps.

### Turn cloud sessions on or off

Sessions that run remotely have their own switch, **Cowork in the cloud**, in [**Organization settings > Cowork**](https://claude.ai/admin-settings/cowork):

* **Team plans**: on by default. An owner can turn it off at any time.
* **Enterprise plans**: off by default. When an owner turns it on, it's on for every member with the User, Admin, Owner, or Primary Owner role. Members whose role is set to **Custom** get it only if one of their [custom roles](https://support.claude.com/en/articles/13930452) includes the Cowork in the cloud capability.

In organizations that have enabled HIPAA, check [Unified Claude Coverage for HIPAA customers](https://support.claude.com/en/articles/17318731) for whether Cowork in the cloud is available.

## Choose what members can do

### Browser use

In Cowork, Claude can open websites in a browser built into the desktop app or in members' own Chrome. You can enable one, both, or neither:

* **Built-in browser**: go to [**Organization settings > Capabilities**](https://claude.ai/admin-settings/capabilities). On Team plans, it's on by default. On Enterprise plans, it's on by default unless you've turned it off. In organizations that have enabled HIPAA, check [Unified Claude Coverage for HIPAA customers](https://support.claude.com/en/articles/17318731) for whether it's available.
* **Claude in Chrome**: go to [**Organization settings > Capabilities**](https://claude.ai/admin-settings/browser-extension) and find **Browser access**. If you don't see it, select **Claude in Chrome** in the settings menu instead. Members also need the extension installed. Check [Claude in Chrome admin controls](https://support.claude.com/en/articles/13065128) for how to deploy it.

Both run the same safety layers: a blocklist for high-risk sites and safety checks on most actions. Those automated checks can see the latest screenshot, and Anthropic can keep a copy of that screenshot in its record of the check. Browser traffic comes from the user's machine, where the desktop app runs. To site operators it looks like traffic from that device, even when the session is steered from web or mobile.

### Computer use

Computer use doesn't work in tasks started with the **Cowork** option. Check [Set up computer use for Team and Enterprise plans](https://support.claude.com/en/articles/18483812) for what it needs.

### Automatically approve mode

In this mode, Claude keeps working without stopping to ask about each step. Two settings in [**Organization settings > Capabilities**](https://claude.ai/admin-settings/capabilities) control it:

* **Allow "Automatically approve" mode**: controls whether members can use the mode. It's on by default. When it's off, the mode doesn't appear in their selector. In organizations that have enabled HIPAA, check [Unified Claude Coverage for HIPAA customers](https://support.claude.com/en/articles/17318731).
* **Start new tasks in "Automatically approve" mode**: controls whether new chats and tasks can start in that mode. It's on unless you turn it off or the first setting is off. On Enterprise plans, new tasks outside the Cowork side panel in Chrome still start in **Manually approve**.

Turning off the second setting doesn't affect scheduled tasks or members who have already picked a mode. Members can switch within any session. Check [Get started with Cowork (Legacy)](/docs/cowork/get-started-legacy#choose-when-claude-asks-for-approval) for how the modes differ.

### Connector tool approvals

**Allow "Always allow" for connector tools**, in [**Organization settings > Capabilities**](https://claude.ai/admin-settings/capabilities), controls whether members can skip per-task approval for connector tools that can make changes. This setting is off by default.

When the setting is off:

* The "Allow for all tasks" option appears grayed out in Cowork's approval dialog, even when your organization-wide tool policies allow these tools.
* Previously saved always-allow preferences for write tools aren't honored. Members approve these tools per task until the setting is turned on. This setting doesn't cover scheduled tasks, or tasks on a member's computer in Automatically approve mode.

Read-only tools are exempt only when the connector annotates them as read-only. Most custom connectors don't annotate their tools, so every tool on those connectors is gated.

On Enterprise plans, this setting works alongside custom role grants, and the most restrictive layer wins. Check [Manage custom roles on Enterprise plans](https://support.claude.com/en/articles/13930452-manage-custom-roles-on-enterprise-plans#h_979e558d00) for how the layers combine.

### Plugins

You can require plugins, install them by default, make them available, or hide them. Check [Manage plugins for your organization](/docs/plugins/admin) for how to set each one.

### Projects

Projects let members keep related tasks together with their own files, links, instructions, and memory. They're available to everyone who has Cowork, with no separate admin controls.

For local sessions, project data is stored on the user's computer; for sessions in the cloud, projects are saved with the member's Claude account. Check [Organize your tasks with projects in Claude Cowork](https://support.claude.com/en/articles/14116274) for how members use them.

### Company branding

Owners can add company branding to the Cowork home screen in **Organization settings**.

## Security, compliance, and monitoring

Check [Unified Claude security best practices](https://trust.anthropic.com/resources?s=3puokpm2aa1nn24nbcp0l\&name=unified-claude-security-best-practices) for the most extensive guidance.

> [!NOTE]
>
> On a HIPAA-ready Enterprise plan, check [Unified Claude Coverage for HIPAA customers](https://support.claude.com/en/articles/17318731) for what your Business Associate Agreement (BAA) covers. Check [Set up Cowork (local mode) for a HIPAA-ready organization](/docs/cowork/hipaa-setup) to prepare members' computers.

### Compliance API

On Enterprise plans, Cowork sessions via Claude, Claude Desktop, and Claude Mobile are captured in the Compliance API. Learn more about [retrieving remote sessions in the Compliance API](https://platform.claude.com/docs/en/manage-claude/compliance-sessions).

### Local conversation storage

For local sessions, Cowork stores conversation history on users' computers. This data is not subject to Anthropic's standard [data retention policies](https://privacy.claude.com/en/articles/7996866-how-long-do-you-store-my-organization-s-data), and admins cannot centrally manage or delete it. Claude Enterprise admins can retrieve this content through the Compliance API. Deletion endpoints for local sessions aren't available yet. In organizations that have enabled HIPAA and turned on the Compliance API, Anthropic captures Cowork sessions that run on members' computers, so that your organization can retrieve them through the Compliance API. The Compliance API returns sessions from the most recent 30 days. If your organization's retention period is shorter than 30 days, the Compliance API returns sessions from that period.

For sessions in the cloud, sessions and files are saved to the member's Claude account.

### OpenTelemetry

Owners can stream Cowork events to SIEM and observability tools through OpenTelemetry. This gives security teams visibility into tool calls, file access, human approval decisions, and more. It doesn't replace audit logging for compliance purposes. Check [Monitoring](/docs/cowork/monitoring) for setup and supported events.

### Endpoint detection and response

For local sessions, admins can run their organization's EDR sensor inside the VM on the user's computer, so activity in the VM reports to the console your security team already uses. This is in beta on macOS and Windows, and it doesn't cover sessions in the cloud. Learn more about [running your EDR sensor in Claude Cowork](https://support.claude.com/en/articles/17828685).

### Network access

Cowork respects your organization's current network egress permissions. Before enabling Cowork, review your network access settings in [**Organization settings > Capabilities**](https://claude.ai/admin-settings/capabilities) under **Code execution**.

Network settings are applied when a new Cowork session is created. If you change the network access mode or add domains to the allowlist during an active conversation, those changes won't take effect in that session. Start a new conversation for the updated settings to apply.

Network egress permissions don't apply to web fetch, [web search](https://support.claude.com/en/articles/10684626), [artifacts](https://support.claude.com/en/articles/17153992-what-are-artifacts-and-how-do-i-use-them), or MCPs, including Claude in Chrome. Check [Answer when Claude asks to fetch a web page](/docs/cowork/guide/web-links) for which links Claude fetches without asking in tasks on a member's computer. You can turn off web search in [**Organization settings > Capabilities**](https://claude.ai/admin-settings/capabilities). You can also turn off Claude in Chrome in **Organization settings**.

### Prompt injection risks

Cowork has unique risks due to its agentic nature and internet access. We've implemented safety measures including model training and content classifiers, but the risk of prompt injection attacks is non-zero.

Users should:

* Avoid granting access to files with sensitive information
* Monitor Claude for suspicious actions
* Limit browser and web access to trusted sources
* Report suspicious behavior immediately

Check [Use Cowork safely](/docs/cowork/safety) for guidance you can share with members.